---
title: Claude Fable 5.2
url: https://platform.claude.com/docs/en/models/fable-5-2/overview
description: "An overview of Claude Fable 5.2: what it's for, model IDs on every platform, context window, output limits, pricing, availability, and resources for building with it."
---

**Latest.** Released November 9, 2026.

For demanding reasoning and long-horizon agentic work

Model ID: `claude-fable-5-2`

Context window: 1M tokens · Max output: 128K tokens · Input pricing: $8 / MTok · Output pricing: $40 / MTok

[Announcement](https://www.anthropic.com/claude-fable-and-mythos-5-2) · [What’s new](https://platform.claude.com/docs/en/models/fable-5-2/whats-new-fable-5-2) · [Migration guide](https://platform.claude.com/docs/en/models/fable-5-2/migration-guide)

## Overview

Claude Fable 5.2 is built for demanding reasoning and long-horizon agentic work. Typical uses include agent sessions that run for hours, multistep deep research, and analysis carried through to a finished document, spreadsheet, or deck.

## Claude Fable 5.2 and Claude Mythos 5.2

[Claude Mythos 5.2](https://platform.claude.com/docs/en/models/mythos-5-2/overview) offers the same capabilities only to organizations verified through Anthropic’s verification programs, such as the [Cyber Verification Program](https://support.claude.com/en/articles/14604842). It shares Claude Fable 5.2’s specifications and pricing. To request access, apply to the program that covers your use case, or contact your account team.

## How it compares

| Model | Context | Max output | Price / MTok | Latency | Thinking | Default effort | Knowledge cutoff |
| :---- | :---- | :---- | :---- | :---- | :---- | :---- | :---- |
| **Claude Fable 5.2** (this model) | 1M | 128K | $8 / $40 | Moderate | Adaptive (always on) | `high` | Jun 2026 |
| [Claude Opus 5.6](https://platform.claude.com/docs/en/models/opus-5-6/overview) | 1M | 128K | $4 / $20 | Moderate | Adaptive (always on) | `medium` | Oct 2026 |
| [Claude Sonnet 5.6](https://platform.claude.com/docs/en/models/sonnet-5-6/overview) | 1M | 128K | $2 / $10 | Fast | Adaptive (always on) | `medium` | Oct 2026 |
| [Claude Haiku 5.5](https://platform.claude.com/docs/en/models/haiku-5-5/overview) | 1M | 128K | From $0.10 / $0.50 | Fastest | Adaptive | `medium` | Jun 2026 |

* **Context:** 1M tokens is roughly 555k words or 2.5M Unicode characters on the current tokenizer (introduced with Claude Opus 4.7); models before it fit about 750k words in 1M tokens. 200k tokens is roughly 150k words.
* **Max output:** Synchronous Messages API limit. On the Message Batches API, Claude Opus 5.5, Claude Opus 5, Claude Sonnet 5.5, Claude Sonnet 5, Claude Haiku 5.5, Claude Opus 4.8, Claude Opus 4.7, Claude Opus 4.6, and Claude Sonnet 4.6 support up to 300k output tokens with the output-300k-2026-03-24 beta header.
* **Price / MTok:** Input / output, base price per million tokens. Batch API requests are 50% off; prompt caching reads cost 10% of the base input price (2.5% on Claude Fable 5.2, Claude Mythos 5.2, Claude Fable 5.1, and Claude Mythos 5.1, 5% on Claude Opus 5.6, Claude Opus 5.5, Claude Sonnet 5.6, and Claude Sonnet 5.5). See Pricing for the full list.
* **Latency:** Comparative latency, relative to the current lineup, as published in the models overview. Actual latency depends on prompt length, output length, and thinking effort.
* **Thinking:** Adaptive thinking lets the model decide how much to think, steered by effort. Extended thinking is the manual budget\_tokens mode on earlier models.
* **Default effort:** The effort parameter’s default on the Claude API. Models without a value don’t support the parameter.
* **Knowledge cutoff:** Reliable knowledge cutoff: the date through which the model’s knowledge is most extensive and reliable.

## Specifications

### Model IDs

| Platform | Model ID |
| :---- | :---- |
| Claude API | `claude-fable-5-2` |
| [Amazon Bedrock (bedrock-runtime)](https://platform.claude.com/docs/en/build-with-claude/claude-on-amazon-bedrock-legacy) | `global.anthropic.claude-fable-5-2` |
| [Claude Models on Google Cloud (Google managed)](https://platform.claude.com/docs/en/build-with-claude/claude-models-on-google-cloud/google-managed) | `claude-fable-5-2` |
| [Microsoft Foundry](https://platform.claude.com/docs/en/build-with-claude/claude-in-microsoft-foundry) | `claude-fable-5-2` |
| [Claude Platform on AWS](https://platform.claude.com/docs/en/build-with-claude/claude-platform-on-aws) | `claude-fable-5-2` |
| [Claude Models on Google Cloud (Anthropic managed)](https://platform.claude.com/docs/en/build-with-claude/claude-models-on-google-cloud/anthropic-managed) | `claude-fable-5-2` |

### Pricing

| Feature | Value |
| :---- | :---- |
| Input | $8 / MTok |
| Output | $40 / MTok |
| [5m cache write](https://platform.claude.com/docs/en/build-with-claude/prompt-caching) | $10 / MTok |
| [1h cache write](https://platform.claude.com/docs/en/build-with-claude/prompt-caching) | $16 / MTok |
| [Cache read](https://platform.claude.com/docs/en/build-with-claude/prompt-caching) | $0.20 / MTok |
| [Batch API](https://platform.claude.com/docs/en/build-with-claude/batch-processing) | 50% discount on input and output |

[Full price list](https://platform.claude.com/docs/en/about-claude/pricing)

### Capabilities

| Feature | Value |
| :---- | :---- |
| [Context window](https://platform.claude.com/docs/en/build-with-claude/context-windows) | 1M tokens |
| Max output | 128K tokens |
| [Thinking](https://platform.claude.com/docs/en/build-with-claude/thinking) | Adaptive (always on) |
| [Default effort](https://platform.claude.com/docs/en/build-with-claude/effort) | `high` |
| Comparative latency | Moderate |
| Input → output | Text and images → text |
| Reliable knowledge cutoff | Jun 2026 |
| Training data cutoff | Jun 2026 |

### Availability

| Feature | Value |
| :---- | :---- |
| [Status](https://platform.claude.com/docs/en/about-claude/model-deprecations) | Active (latest) |
| Released | November 9, 2026 |
| Retirement | Not sooner than November 9, 2027 |
| Platforms | Claude API, [Amazon Bedrock (bedrock-runtime)](https://platform.claude.com/docs/en/build-with-claude/claude-on-amazon-bedrock-legacy), [Claude Models on Google Cloud (Google managed)](https://platform.claude.com/docs/en/build-with-claude/claude-models-on-google-cloud/google-managed), [Microsoft Foundry](https://platform.claude.com/docs/en/build-with-claude/claude-in-microsoft-foundry), [Claude Platform on AWS](https://platform.claude.com/docs/en/build-with-claude/claude-platform-on-aws), [Claude Models on Google Cloud (Anthropic managed)](https://platform.claude.com/docs/en/build-with-claude/claude-models-on-google-cloud/anthropic-managed) |

## Good to know

* Adaptive thinking is always on and can’t be turned off. Control thinking depth with the [effort parameter](https://platform.claude.com/docs/en/build-with-claude/effort).
* Forced tool use (`tool_choice` types `any` and `tool`) returns a 400 error. See [Thinking and tool choice](https://platform.claude.com/docs/en/models/fable-5-2/whats-new-fable-5-2#thinking-and-tool-choice).
* Omit `temperature`, `top_p`, and `top_k`. See [Sampling parameters](https://platform.claude.com/docs/en/build-with-claude/thinking/reference/configuration#sampling-parameters) for the values that return a 400 error.
* Claude Fable 5.2 requires 30-day data retention and isn’t available under legacy zero data retention (Legacy ZDR) unless expressly authorized by Anthropic. See [Model-specific data retention requirements](https://platform.claude.com/docs/en/manage-claude/api-and-data-retention#model-specific-data-retention-requirements).
* Query limits and capabilities programmatically with the [Models API](https://platform.claude.com/docs/en/api/models/list).

## Resources

<CardGroup cols={3}>
  <Card title="Prompting Claude Fable 5.2" icon="lightbulb" href="https://platform.claude.com/docs/en/build-with-claude/prompt-engineering/prompting-claude-fable-5-2">
    Behavioral differences and prompting patterns specific to Claude Fable 5.2.
  </Card>

  <Card title="Claude Fable 5.2 migration guide" icon="arrow-right" href="https://platform.claude.com/docs/en/models/fable-5-2/migration-guide">
    What changes when you move from Claude Fable 5.1 or from a Claude Opus model.
  </Card>

  <Card title="Preserved thinking" icon="brain" href="https://platform.claude.com/docs/en/build-with-claude/preserved-thinking">
    Editing earlier turns invalidates thinking blocks.
  </Card>

  <Card title="Adaptive thinking" icon="brain" href="https://platform.claude.com/docs/en/build-with-claude/thinking/adaptive">
    How adaptive thinking works. It’s the only thinking mode on Claude Fable 5.2.
  </Card>

  <Card title="Effort" icon="sliders" href="https://platform.claude.com/docs/en/build-with-claude/effort">
    The control for thinking depth, latency, and cost. Choose a level for each workload.
  </Card>

  <Card title="Refusals and fallback" icon="shield" href="https://platform.claude.com/docs/en/build-with-claude/refusals-and-fallback">
    Handle classifier refusals and retry on another Claude model.
  </Card>

  <Card title="Fast mode" icon="lightning" href="https://platform.claude.com/docs/en/build-with-claude/fast-mode">
    Faster output from Claude Fable 5.2 in Messages API requests, at premium pricing.
  </Card>
</CardGroup>

## Reference

<CardGroup cols={3}>
  <Card title="System prompt" icon="text" href="https://platform.claude.com/docs/en/release-notes/system-prompts/claude-fable-5-2">
    The system prompt Claude Fable 5.2 uses on claude.ai and the Claude apps.
  </Card>

  <Card title="System card" icon="file" href="https://www.anthropic.com/document/claude-fable-5-2-mythos-5-2-system-card">
    Safety evaluations and deployment decisions for Claude Fable 5.2 and Claude Mythos 5.2.
  </Card>

  <Card title="Pricing" icon="coins" href="https://platform.claude.com/docs/en/about-claude/pricing">
    Full price list, including batch discounts and prompt caching rates.
  </Card>

  <Card title="Model IDs and versioning" icon="fingerprint" href="https://platform.claude.com/docs/en/about-claude/models/model-ids-and-versions">
    How model IDs, aliases, and pinned snapshots work.
  </Card>

  <Card title="Model deprecations" icon="clock" href="https://platform.claude.com/docs/en/about-claude/model-deprecations">
    Lifecycle status and retirement commitments for every Claude model.
  </Card>
</CardGroup>