---
title: Claude Fable 5.2 and Claude Mythos 5.2 migration guide
url: https://platform.claude.com/docs/en/models/fable-5-2/migration-guide
description: Switch to Claude Fable 5.2 and Claude Mythos 5.2 from Claude Fable 5.1, Claude Mythos 5.1, or another Claude Fable, Claude Mythos, or Claude Opus model with this migration guide. The guidance to enable Claude Fable 5.2 and Claude Mythos 5.2 includes model IDs, breaking changes, and migration checklists.
---

Let Claude help you migrate your code

Migrate an existing project:

```text
/claude-api migrate this project to claude-fable-5-2
```

Check what would break:

```text
/claude-api list what breaks moving to claude-fable-5-2. Don’t edit code.
```

Explain it:

```text
Read https://platform.claude.com/docs/en/models/fable-5-2/migration-guide and explain what changes moving to Claude Fable 5.2
```

<Note>
  This guide covers migrating [Messages API](https://platform.claude.com/docs/en/build-with-claude/working-with-messages) code. If you use [Claude Managed Agents](https://platform.claude.com/docs/en/managed-agents/overview), follow the [steps for moving an agent to a new model](https://platform.claude.com/docs/en/managed-agents/migration#prepare-for-the-new-model).
</Note>

If your Claude Managed Agents agent has an advisor, the advisor’s `model` is a second model name to update: set it to `claude-fable-5-2` or `claude-mythos-5-2` when you change the agent’s model. See [A Claude Fable 5.2 executor needs a Claude Fable 5.2 or Claude Mythos 5.2 advisor](https://platform.claude.com/docs/en/models/fable-5-2/migration-guide#fable-5-2-advisor-pairs). If the agent’s `model` object sets `speed: "fast"`, remove that setting too.

Review the [baseline settings](https://platform.claude.com/docs/en/models/fable-5-2/migration-guide#baseline-settings), and then go to the section for the model you use now:

* **Fable:** Migrate [from Claude Fable 5.1](https://platform.claude.com/docs/en/models/fable-5-2/migration-guide#migrating-from-claude-fable-5-1-to-claude-fable-5-2) or [from Claude Fable 5](https://platform.claude.com/docs/en/models/fable-5-2/migration-guide#migrating-from-claude-fable-5-to-claude-fable-5-2).
* **Mythos:** Migrate [from Claude Mythos 5.1](https://platform.claude.com/docs/en/models/fable-5-2/migration-guide#migrating-from-claude-mythos-5-1-to-claude-mythos-5-2) or [from Claude Mythos 5](https://platform.claude.com/docs/en/models/fable-5-2/migration-guide#migrating-from-claude-mythos-5-to-claude-mythos-5-2).
* **Opus:** Migrate [from Claude Opus 5.6](https://platform.claude.com/docs/en/models/fable-5-2/migration-guide#migrating-from-claude-opus-5-6-to-claude-fable-5-2), [from Claude Opus 5.5](https://platform.claude.com/docs/en/models/fable-5-2/migration-guide#migrating-from-claude-opus-5-5-to-claude-fable-5-2), [from Claude Opus 5](https://platform.claude.com/docs/en/models/fable-5-2/migration-guide#migrating-from-claude-opus-5-to-claude-fable-5-2), or [from Claude Opus 4.8 or earlier](https://platform.claude.com/docs/en/models/fable-5-2/migration-guide#migrating-from-claude-opus-4-8-to-claude-fable-5-2).

For an overview of the release, see [What’s new in Claude Fable 5.2](https://platform.claude.com/docs/en/models/fable-5-2/whats-new-fable-5-2). For behavioral differences and model-specific prompting patterns, see [Prompting Claude Fable 5.2](https://platform.claude.com/docs/en/build-with-claude/prompt-engineering/prompting-claude-fable-5-2).

## Availability and baseline settings

Claude Fable 5.2 is available on the Claude API, [Amazon Bedrock (`bedrock-runtime`)](https://platform.claude.com/docs/en/build-with-claude/claude-on-amazon-bedrock-legacy), [Claude Platform on AWS](https://platform.claude.com/docs/en/build-with-claude/claude-platform-on-aws), [Claude Models on Google Cloud (Anthropic managed)](https://platform.claude.com/docs/en/build-with-claude/claude-models-on-google-cloud/anthropic-managed), [Claude Models on Google Cloud (Google managed)](https://platform.claude.com/docs/en/build-with-claude/claude-models-on-google-cloud/google-managed), and [Microsoft Foundry](https://platform.claude.com/docs/en/build-with-claude/claude-in-microsoft-foundry). [Claude Mythos 5.2](https://platform.claude.com/docs/en/models/mythos-5-2/overview) has the same capabilities and is available only to organizations verified through Anthropic’s verification programs, such as the [Cyber Verification Program](https://support.claude.com/en/articles/14604842).

Requests to `claude-fable-5-2` and `claude-mythos-5-2` follow the same rules:

* **Thinking:** [Adaptive thinking](https://platform.claude.com/docs/en/build-with-claude/thinking) is always on, unchanged from Claude Fable 5.1. The model determines when and how much to think, and the [effort](https://platform.claude.com/docs/en/build-with-claude/effort) parameter controls how deeply. Both `thinking: {type: "disabled"}` and manual extended thinking (`thinking: {type: "enabled", budget_tokens: N}`) return a 400 error.
* **Effort:** All five [effort](https://platform.claude.com/docs/en/build-with-claude/effort) levels are supported, and the default is `high`, unchanged from Claude Fable 5.1. See [Recommended effort levels for Claude Fable 5.2](https://platform.claude.com/docs/en/build-with-claude/effort#recommended-effort-levels-for-claude-fable-5-2).
* **Prefill:** Prefilling the assistant message returns a 400 error, unchanged from Claude Fable 5.1. Use system prompt instructions instead.
* **Sampling parameters:** Omit `temperature`, `top_p`, and `top_k`, as on Claude Fable 5.1. See [Sampling parameters](https://platform.claude.com/docs/en/build-with-claude/thinking/reference/configuration#sampling-parameters) for the values that return a 400 error.
* **Tool choice:** `{type: "auto"}` (the default) and `{type: "none"}` are supported. Forcing a tool call with `{type: "any"}` or `{type: "tool", name: "..."}` returns a 400 error, unchanged from Claude Fable 5.1.
* **Structured outputs:** In an organization with [customer-managed encryption keys](https://platform.claude.com/docs/en/manage-claude/cmek) (CMEK), [structured outputs](https://platform.claude.com/docs/en/build-with-claude/structured-outputs) aren’t available for either model, as for Claude Fable 5.1. That covers both strict tool use and JSON outputs. If your requests set `strict: true` or `output_config.format` there, remove them and validate the output in your code.

The two models handle thinking blocks the same way:

* **Preserved thinking across models:** Some model switches, such as a switch back to Claude Fable 5.1, drop the conversation’s reasoning without an error. Before you move a conversation to or from either model, check [which switches keep the reasoning](https://platform.claude.com/docs/en/models/fable-5-2/whats-new-fable-5-2#thinking-blocks-are-tied-to-the-model-that-produced-them).
* **Account-bound thinking:** Thinking blocks from Claude Fable 5.2 and Claude Mythos 5.2 work only in the account that produced them, or in an account linked to it. When another account sends one of these blocks, the API drops the block before the model receives it, and the request succeeds. On the Claude API and Claude Models on Google Cloud (Google managed), with the `thinking-binding-controls-2026-08-01` beta header, the response lists each dropped block in `input_transformations` with `reason: "organization_binding_mismatch"`. See [Accounts and cloud platforms](https://platform.claude.com/docs/en/build-with-claude/preserved-thinking#account-bound-thinking).

They also have the following in common:

* **Context window and output:** A [1M token context window](https://platform.claude.com/docs/en/build-with-claude/context-windows) by default, and up to 128k output tokens for each request.
* **Pricing:** $8 USD per million input tokens and $40 USD per million output tokens, compared with $10 USD and $50 USD on Claude Fable 5.1 and Claude Mythos 5.1. Prompt cache reads are $0.20 USD per million tokens, compared with $0.25 USD on those models. See [Pricing](https://platform.claude.com/docs/en/about-claude/pricing).
* **Data retention:** Both models are designated [Covered Models](https://platform.claude.com/docs/en/manage-claude/api-and-data-retention#model-specific-data-retention-requirements) and require 30-day data retention, the same as Claude Fable 5.1 and Claude Mythos 5.1. They aren’t available under legacy zero data retention (Legacy ZDR) arrangements unless expressly authorized by Anthropic. On the Claude API, a request from an organization or workspace without 30-day retention fails. Organizations with a Legacy ZDR arrangement should contact their Anthropic account team or configure retention for individual workspaces. See [Model-specific data retention requirements](https://platform.claude.com/docs/en/manage-claude/api-and-data-retention#model-specific-data-retention-requirements) for details on each platform.
* **Priority Tier:** Neither model is supported on [Priority Tier](https://platform.claude.com/docs/en/api/service-tiers#supported-models).
* **Fast mode:** Both models support [fast mode](https://platform.claude.com/docs/en/build-with-claude/fast-mode) in Messages API requests. For each model’s platforms, see [Availability of fast mode](https://platform.claude.com/docs/en/build-with-claude/fast-mode#feature-availability).

The two models differ in availability and rate limits:

* **Availability:** On the Claude API, Claude Fable 5.2 doesn’t require access approval. To request access to Claude Mythos 5.2, apply to the verification program that covers your use case, or contact your Anthropic account team.
* **Rate limits:** Claude Fable 5.2 has its own rate limit, separate from the combined limit that Claude Fable 5.1 and Claude Fable 5 share. Claude Mythos 5.2 shares one combined limit with Claude Mythos 5.1 and Claude Mythos 5. See [Rate limits](https://platform.claude.com/docs/en/api/rate-limits#rate-limits).

## Migrating to Claude Fable 5.2 from Claude Fable 5.1

Migration is mostly drop-in. The API surface, always-on adaptive thinking, the forced tool choice restriction, and the data retention requirement all match Claude Fable 5.1. Claude Fable 5.2 can also return the `"cryptanalysis"` [refusal category](https://platform.claude.com/docs/en/build-with-claude/refusals-and-fallback/reference/categories). Claude Fable 5.2 costs less: $8 USD per million input tokens and $40 USD per million output tokens, compared with $10 USD and $50 USD on Claude Fable 5.1. Four changes can break your code. Failing the [prefix check](https://platform.claude.com/docs/en/build-with-claude/preserved-thinking/prefix-checks#prefix-check), which catches edits to earlier turns, returns a 400 error (see [Thinking block bound to a different conversation](https://platform.claude.com/docs/en/api/errors#thinking-block-conversation-mismatch)). Claude Fable 5.1 can’t read Claude Fable 5.2’s thinking blocks. The earlier computer use tool, `computer_20251124`, returns a 400 error on every platform except Amazon Bedrock. With the advisor tool, a Claude Fable 5.2 executor accepts only Claude Fable 5.2 or Claude Mythos 5.2 as its advisor.

### Update your model name

```python
model = "claude-fable-5-1"  # Before
model = "claude-fable-5-2"  # After
```

The model ID is `claude-fable-5-2` on every platform except Amazon Bedrock. There, send an [inference profile ID](https://platform.claude.com/docs/en/build-with-claude/claude-on-amazon-bedrock-legacy#api-model-ids), such as `global.anthropic.claude-fable-5-2`, to the `bedrock-runtime` endpoint, the only one that serves the model.

### Breaking changes

1. **Failed prefix checks return a 400 error:** On Claude Fable 5.2, each request gets a [prefix check](https://platform.claude.com/docs/en/build-with-claude/preserved-thinking/prefix-checks#prefix-check). A prefix check fails if you change `system`, `tools`, or earlier messages mid-conversation and then send thinking blocks back. If a prefix check fails, the request receives a 400 error.

   Nothing changes for you if Claude Code, claude.ai, [Claude Managed Agents](https://platform.claude.com/docs/en/managed-agents/overview), or the [Claude Agent SDK](https://code.claude.com/docs/en/agent-sdk/overview) manages your conversation history. If your code builds the `messages` array itself, compare what it does between requests with [If your code changes the system prompt, tools, or history](https://platform.claude.com/docs/en/build-with-claude/preserved-thinking/prefix-checks#what-to-check). If your code makes one of those changes between requests, the thinking that already follows the change is invalid. A later request that sends it back returns a 400 error:

   ```text wrap
   messages.5.content.0: Invalid `signature` in `thinking` block. The block is bound to a different conversation. Remove the block, or set `thinking.block_binding.prefix_mismatch_behavior` to "drop_block". That setting requires the `thinking-binding-controls-2026-08-01` value in the `anthropic-beta` header.
   ```

   Retrying the same request body doesn’t clear the error. To find these edits before you switch production traffic, run the test in [Test your code for prefix check failures](https://platform.claude.com/docs/en/build-with-claude/preserved-thinking/fix-bound-to-a-different-conversation#how-to-tell-whether-your-integration-is-impacted) against the model you use now, Claude Fable 5.1 or Claude Opus 5.5. If you use the [MCP connector](https://platform.claude.com/docs/en/agents-and-tools/mcp-connector) without [pinning a server’s tool list](https://platform.claude.com/docs/en/agents-and-tools/mcp-connector#pin-mcp-tool-list), also run the test against `claude-fable-5-2`. For Claude Fable 5.2 thinking blocks, a tool list that changes between requests is an edit. For Claude Fable 5.1 or Claude Opus 5.5 blocks, it isn’t. For the fix for each pattern, see [Change tools or instructions without failing the prefix check](https://platform.claude.com/docs/en/build-with-claude/preserved-thinking/change-tools-or-instructions).

   In production, leave `prefix_mismatch_behavior` at its default, `"error"`, if a mismatch can only mean a bug in your code. To drop the affected blocks and continue without that reasoning while you fix the edit, set it to `"drop_block"`. Treat that as a stopgap, not a long-term setting: [dropping blocks can raise output tokens](https://platform.claude.com/docs/en/build-with-claude/preserved-thinking/fix-bound-to-a-different-conversation#drop-block-cost).

   You can continue a Claude Fable 5.1 or Claude Opus 5.5 conversation on Claude Fable 5.2. If you changed `system`, `tools`, or earlier messages in it, it can get the 400 error: see [Thinking block bound to a different conversation](https://platform.claude.com/docs/en/api/errors#thinking-block-conversation-mismatch).

2. **Claude Fable 5.1 can’t read Claude Fable 5.2’s thinking blocks:** Claude Fable 5.2 reads Claude Fable 5.1’s blocks, so a conversation that moves from `claude-fable-5-1` onto `claude-fable-5-2` keeps its earlier reasoning.

   If a router switch, a client-side retry, or a [classifier refusal fallback](https://platform.claude.com/docs/en/build-with-claude/refusals-and-fallback) moves a conversation from Claude Fable 5.2 to another model, Claude Fable 5.1 included, the API drops the blocks that model can’t read. The request succeeds, and you aren’t billed for the dropped input tokens. The model then works without that reasoning, which can raise cost and latency on the first turn after the switch.

   With the `thinking-binding-controls-2026-08-01` beta header, `input_transformations` lists each dropped block with `reason: "model_binding_mismatch"`. See [Switch models and back](https://platform.claude.com/docs/en/build-with-claude/preserved-thinking#switching-models).

3. **Use the computer use toolset instead of `computer_20251124`:** A `tools` entry of type `computer_20251124` returns a 400 error on every platform except Amazon Bedrock. Declare the `computer_toolset_20260801` toolset instead: drop the beta header and send the entry with no `name` or display dimensions. Then update your agent loop for the toolset (see [Migrate from `computer_20251124`](https://platform.claude.com/docs/en/agents-and-tools/tool-use/computer-use-tool#migrate-from-computer-20251124)). On Amazon Bedrock, Claude Fable 5.2 and Claude Mythos 5.2 accept the earlier tool: with the InvokeModel API, send `computer-use-2025-11-24` in the `anthropic_beta` array of the request body.

4. **A Claude Fable 5.2 executor needs a Claude Fable 5.2 or Claude Mythos 5.2 advisor:** With the [advisor tool](https://platform.claude.com/docs/en/agents-and-tools/tool-use/advisor-tool), which is in beta, the advisor must be at least as capable as the executor. A Claude Fable 5.2 or Claude Mythos 5.2 executor accepts only Claude Fable 5.2 or Claude Mythos 5.2 as its advisor. For these executors, any other advisor, including Claude Fable 5.1 and Claude Mythos 5.1, returns a 400 `invalid_request_error`. See [Model compatibility](https://platform.claude.com/docs/en/agents-and-tools/tool-use/advisor-tool#model-compatibility).

   When you change the executor’s model ID, set the `model` in the advisor tool definition to `claude-fable-5-2` or `claude-mythos-5-2`. Changing the advisor’s `model` is an edit to `tools`, so make the change in new conversations. A request that sends earlier thinking blocks back after the change fails the [prefix check](https://platform.claude.com/docs/en/build-with-claude/preserved-thinking/prefix-checks#prefix-check). The request returns a 400 error, unless you set `prefix_mismatch_behavior` to `"drop_block"`.

   To keep your current executor and change only the advisor, set the advisor’s `model` to `claude-fable-5-2`: every executor model accepts it.

   A Claude Fable 5.2 advisor returns its advice encrypted. If your code reads the advice text, see [Result variants](https://platform.claude.com/docs/en/agents-and-tools/tool-use/advisor-tool#result-variants).

   If a [Claude Managed Agents](https://platform.claude.com/docs/en/managed-agents/overview) agent has an advisor, the same model requirements apply to that advisor. When you change the agent’s model, set that advisor’s `model` to `claude-fable-5-2` or `claude-mythos-5-2`. See [Give the session an advisor](https://platform.claude.com/docs/en/managed-agents/multiagent-orchestration#give-the-session-an-advisor).

### Behavior changes

1. **Prompt lines that ask for less thinking don’t stop the model from thinking at `medium` effort and above:** Claude Fable 5.1 usually follows a line such as “answer directly without deliberating.” In Anthropic’s testing, such a line didn’t stop Claude Fable 5.2 from thinking at `medium` and above. Remove these lines and lower the effort level. See [Calibrate effort](https://platform.claude.com/docs/en/build-with-claude/prompt-engineering/prompting-claude-fable-5-2#calibrate-effort).
2. **The model can start subagents to review its own work at higher effort:** In an agentic coding product at higher effort levels, such as `xhigh` and `max`, Anthropic observed Claude Fable 5.2 using subagents to review its own work. Claude Fable 5.1 didn’t do this on the same tasks. Subagents can account for a large part of what a session costs. See [Set expectations for subagents](https://platform.claude.com/docs/en/build-with-claude/prompt-engineering/prompting-claude-fable-5-2#set-expectations-for-subagents).
3. **A small `max_tokens` can leave no room for text:** Thinking tokens count toward `max_tokens`, so a request with a small `max_tokens` can stop with `stop_reason: "max_tokens"` after a `thinking` block and before any text. A prompt line that usually keeps Claude Fable 5.1 from thinking doesn’t keep Claude Fable 5.2 from thinking at `medium` effort and above. So a request that relied on such a line to fit a small `max_tokens` on Claude Fable 5.1 can run out of tokens before any text on Claude Fable 5.2. Raise `max_tokens` to leave room for thinking, or choose a lower [effort](https://platform.claude.com/docs/en/build-with-claude/effort) level.

For the other behaviors to check when you carry prompts over, see [Behavior differences](https://platform.claude.com/docs/en/models/fable-5-2/whats-new-fable-5-2#behavior-differences).

### Migration checklist

* Update the model name from `claude-fable-5-1` to `claude-fable-5-2`.
* Check your [rate limits](https://platform.claude.com/docs/en/api/rate-limits#rate-limits) before you move production traffic. Claude Fable 5.2 has its own rate limit, separate from the one Claude Fable 5.1 and Claude Fable 5 share.
* If you use computer use through `computer_20251124` anywhere except Amazon Bedrock, Claude Fable 5.2 returns a 400 error for that tool. Declare `computer_toolset_20260801` instead and update your agent loop for the toolset.
* If you use the advisor tool with Claude Fable 5.2 as the executor, set the advisor’s `model` to `claude-fable-5-2` or `claude-mythos-5-2`.
* If your code builds the `messages` array itself, run a session with the `thinking-binding-controls-2026-08-01` beta header and `prefix_mismatch_behavior: "drop_block"`, log `input_transformations`, and fix every `prefix_binding_mismatch` entry.
* Pick a production `prefix_mismatch_behavior`: `"error"` (the default), or `"drop_block"` as a stopgap while you fix the edits, because [dropping blocks can raise output tokens](https://platform.claude.com/docs/en/build-with-claude/preserved-thinking/fix-bound-to-a-different-conversation#drop-block-cost). Monitor the 400 errors or the `input_transformations` entries.
* Keep passing `thinking` blocks back unchanged on every turn, including empty ones. If a router or fallback can move a conversation from Claude Fable 5.2 to Claude Fable 5.1, expect Claude Fable 5.1 to run without Claude Fable 5.2’s blocks.
* If you replay stored conversations through a different account, replay each one through the account that produced it, or an account linked to it. The API drops Claude Fable 5.2 thinking blocks that another account produced. See [Accounts and cloud platforms](https://platform.claude.com/docs/en/build-with-claude/preserved-thinking#account-bound-thinking).
* Re-run your [effort sweep](https://platform.claude.com/docs/en/build-with-claude/effort#recommended-effort-levels-for-claude-fable-5-2) on your own evals, and re-baseline cost and latency.
* Check the system prompts, skills, and other instructions you carry over against [Review prompts and harnesses designed for earlier models](https://platform.claude.com/docs/en/build-with-claude/prompt-engineering/prompting-claude-fable-5-2#review-instructions-written-for-earlier-models).

## Migrating to Claude Mythos 5.2 from Claude Mythos 5.1

[Claude Mythos 5.2](https://platform.claude.com/docs/en/models/mythos-5-2/overview) is the counterpart to Claude Fable 5.2 for organizations verified through Anthropic’s verification programs, such as the [Cyber Verification Program](https://support.claude.com/en/articles/14604842). Confirm that your organization has access to Claude Mythos 5.2 before you switch model IDs.

On Claude Mythos 5.2, a request that fails the [prefix check](https://platform.claude.com/docs/en/build-with-claude/preserved-thinking/prefix-checks#prefix-check) gets a 400 error. On Amazon Bedrock, this error is a breaking change from Claude Mythos 5.1. If your code changes `system`, `tools`, or earlier messages between requests, see [Editing earlier turns invalidates thinking blocks](https://platform.claude.com/docs/en/models/fable-5-2/migration-guide#fable-5-2-edited-history) for what to change and how to test, and run the test against `claude-mythos-5-2`.

Claude Mythos 5.2 reads Claude Mythos 5.1’s thinking blocks, so a conversation that moves from `claude-mythos-5-1` onto `claude-mythos-5-2` keeps its earlier reasoning. In the other direction, Claude Mythos 5.1 can’t read Claude Mythos 5.2’s blocks: the API drops them, and the request succeeds. See [Switch models and back](https://platform.claude.com/docs/en/build-with-claude/preserved-thinking#switching-models).

With the [advisor tool](https://platform.claude.com/docs/en/agents-and-tools/tool-use/advisor-tool), which is in beta, a Claude Mythos 5.2 executor accepts only Claude Mythos 5.2 or Claude Fable 5.2 as its advisor. A Claude Mythos 5.1 or Claude Fable 5.1 advisor returns a 400 error. See [A Claude Fable 5.2 executor needs a Claude Fable 5.2 or Claude Mythos 5.2 advisor](https://platform.claude.com/docs/en/models/fable-5-2/migration-guide#fable-5-2-advisor-pairs).

Claude Mythos 5.2 supports computer use through the `computer_toolset_20260801` toolset. A `tools` entry of type `computer_20251124` returns a 400 error on every platform except Amazon Bedrock, where the earlier tool works. See [Use the computer use toolset instead of `computer_20251124`](https://platform.claude.com/docs/en/models/fable-5-2/migration-guide#fable-5-2-computer-use).

Claude Mythos 5.2 costs $8 USD per million input tokens and $40 USD per million output tokens, compared with $10 USD and $50 USD on Claude Mythos 5.1. Prompt cache reads are $0.20 USD per million tokens, compared with $0.25 USD.

### Update your model name

```python
model = "claude-mythos-5-1"  # Before
model = "claude-mythos-5-2"  # After
```

### Migration checklist

* Update the model name from `claude-mythos-5-1` to `claude-mythos-5-2`.
* If you use computer use through `computer_20251124` anywhere except Amazon Bedrock, Claude Mythos 5.2 returns a 400 error for that tool. Declare `computer_toolset_20260801` instead and update your agent loop for the toolset.
* If you use the advisor tool with Claude Mythos 5.2 as the executor, set the advisor’s `model` to `claude-mythos-5-2` or `claude-fable-5-2`.
* Keep passing `thinking` blocks back unchanged on every turn, including empty ones.
* If you replay stored conversations through a different account, replay each one through the account that produced it, or an account linked to it. The API drops Claude Mythos 5.2 thinking blocks that another account produced. See [Accounts and cloud platforms](https://platform.claude.com/docs/en/build-with-claude/preserved-thinking#account-bound-thinking).
* If your code builds the `messages` array itself, run the test in [Editing earlier turns invalidates thinking blocks](https://platform.claude.com/docs/en/models/fable-5-2/migration-guide#fable-5-2-edited-history) against `claude-mythos-5-2`, fix every `prefix_binding_mismatch` entry, and keep conversation history append-only (see [What counts as a change](https://platform.claude.com/docs/en/build-with-claude/preserved-thinking/prefix-checks#what-counts-as-an-edit)). An append-only history also keeps the prompt cache warm.
* Handle `stop_reason: "refusal"` and read `stop_details.category` before response content. See [Refusals and fallback](https://platform.claude.com/docs/en/build-with-claude/refusals-and-fallback).
* Re-run your effort sweep, and re-baseline cost and latency.
* Check the system prompts, skills, and other instructions you carry over against [Review prompts and harnesses designed for earlier models](https://platform.claude.com/docs/en/build-with-claude/prompt-engineering/prompting-claude-fable-5-2#review-instructions-written-for-earlier-models).

## Migrating to Claude Fable 5.2 from Claude Opus 5.6

Most of the steps for Claude Opus 5.5 apply to Claude Opus 5.6, which has the same prices, rate limits, and default effort. First, plan for the steps that differ:

* **Model switches:** Claude Fable 5.2 can’t read Claude Opus 5.6’s thinking blocks, so the API drops them without an error. If a conversation needs its earlier reasoning, finish it on Claude Opus 5.6. A switch from Claude Fable 5.2 to Claude Opus 5.6 keeps the reasoning.
* **Fallback models:** If you name `claude-opus-5-5` as a fallback model, replace it with one of Claude Fable 5.2’s [permitted fallback targets](https://platform.claude.com/docs/en/build-with-claude/refusals-and-fallback/reference/fallback-models#permitted-fallback-models).
* **Structured outputs:** Check your requests against Claude Fable 5.2’s lower [schema complexity limits](https://platform.claude.com/docs/en/build-with-claude/structured-outputs/earlier-models#complexity-limits), such as 20 strict tools instead of 256. A request over a limit returns a 400 error.
* **Prefix checks:** If your code passes the [prefix check](https://platform.claude.com/docs/en/build-with-claude/preserved-thinking/prefix-checks#prefix-check) on Claude Opus 5.6, you don’t need to test it again. Claude Fable 5.2 checks for the same edits to earlier turns.

Then, work through [Migrating to Claude Fable 5.2 from Claude Opus 5.5](https://platform.claude.com/docs/en/models/fable-5-2/migration-guide#migrating-from-claude-opus-5-5-to-claude-fable-5-2) with `claude-opus-5-6` as the model ID you replace. If you use fast mode, check [Availability of fast mode](https://platform.claude.com/docs/en/build-with-claude/fast-mode#feature-availability) for each model’s platforms.

## Migrating to Claude Fable 5.2 from Claude Opus 5.5

Claude Fable 5.2 uses the same Messages API and tool use patterns as [Claude Opus 5.5](https://platform.claude.com/docs/en/models/opus-5-5/overview). Both models always think adaptively and return a 400 error for forced tool choice, so those parts of your requests carry over. The following differences apply when you move traffic, or a fallback path, onto Claude Fable 5.2.

### Update your model name

```python
model = "claude-opus-5-5"  # Before
model = "claude-fable-5-2"  # After
```

### What changes

1. **Data retention is required:** Claude Fable 5.2 requires 30-day data retention and isn’t available under a legacy zero data retention (Legacy ZDR) arrangement unless expressly authorized by Anthropic. If your organization or workspace runs Claude Opus 5.5 under Legacy ZDR, enable 30-day retention for a workspace or contact your Anthropic account team before you switch. Otherwise, on the Claude API, every request to Claude Fable 5.2 returns a 400 `invalid_request_error`. See [Model-specific data retention requirements](https://platform.claude.com/docs/en/manage-claude/api-and-data-retention#model-specific-data-retention-requirements).

2. **Failed prefix checks return a 400 error:** On Claude Fable 5.2, each request gets a [prefix check](https://platform.claude.com/docs/en/build-with-claude/preserved-thinking/prefix-checks#prefix-check). A prefix check fails if you change `system`, `tools`, or earlier messages mid-conversation and then send thinking blocks back. If a prefix check fails, the request receives a 400 error. To test your code before you switch, see [how to find requests that fail](https://platform.claude.com/docs/en/models/fable-5-2/migration-guide#fable-5-2-preserved-thinking).

3. **Claude Opus 5.5 can’t read Claude Fable 5.2’s thinking blocks:** A conversation that moves from Claude Fable 5.2 to Claude Opus 5.5 keeps its text and tool calls, but the turns after the switch run without Claude Fable 5.2’s reasoning. The API drops those blocks before the model receives them, the request succeeds, and the dropped blocks aren’t billed. Expect higher cost and latency on the first turn after the switch. In the other direction, Claude Fable 5.2 reads Claude Opus 5.5’s thinking blocks, so a conversation that moves from `claude-opus-5-5` onto `claude-fable-5-2` keeps its earlier reasoning.

4. **Safety classifiers and fallback:** Claude Fable 5.2 runs safety classifiers that cover all of Claude Fable 5.1’s `stop_details` categories. It can also return `"cryptanalysis"`. Handle every category in the [refusal category table](https://platform.claude.com/docs/en/build-with-claude/refusals-and-fallback/reference/categories), not only the ones you’ve seen from Claude Opus 5.5. To re-run declined requests on another model, set `fallbacks: "default"`, which retries on the model Anthropic recommends for that category, or build your own retry. That parameter is in beta on the Claude API and Claude Models on Google Cloud (Anthropic managed), and needs the `server-side-fallback-2026-07-01` beta header. For Claude Fable 5.2’s permitted fallback targets, see [Permitted fallback models](https://platform.claude.com/docs/en/build-with-claude/refusals-and-fallback/reference/fallback-models#permitted-fallback-models). With `fallbacks: "default"`, the API doesn’t retry `"reasoning_extraction"` declines and returns them to you. The fallback model doesn’t receive Claude Fable 5.2’s thinking blocks. See [Refusals and fallback](https://platform.claude.com/docs/en/build-with-claude/refusals-and-fallback).

5. **Pricing:** Claude Fable 5.2 costs $8 USD per million input tokens and $40 USD per million output tokens, compared with $4 USD and $20 USD for Claude Opus 5.5. Prompt cache reads are $0.20 USD per million tokens on both models. See [Pricing](https://platform.claude.com/docs/en/about-claude/pricing).

6. **Fast mode:** Claude Fable 5.2 supports [fast mode](https://platform.claude.com/docs/en/build-with-claude/fast-mode) (`speed: "fast"`) in Messages API requests on the Claude API, as Claude Opus 5.5 does. Fast mode for Claude Fable 5.2 costs $16 USD per million input tokens and $80 USD per million output tokens, compared with $8 USD and $40 USD for Claude Opus 5.5 in fast mode. See [Fast mode pricing](https://platform.claude.com/docs/en/about-claude/pricing#fast-mode-pricing).

   Claude Fable 5.2 also supports fast mode on [Claude Models on Google Cloud (Anthropic managed)](https://platform.claude.com/docs/en/build-with-claude/claude-models-on-google-cloud/anthropic-managed), with the same `speed: "fast"` setting.

   Claude Fable 5.2 also supports fast mode on [Claude Models on Google Cloud (Google managed)](https://platform.claude.com/docs/en/build-with-claude/claude-models-on-google-cloud/google-managed), with the same `speed: "fast"` setting. Google Cloud sets its prices there. See [Cloud platform pricing](https://platform.claude.com/docs/en/about-claude/pricing#cloud-platform-pricing).

   Claude Fable 5.2 also supports fast mode on [Claude in Microsoft Foundry](https://platform.claude.com/docs/en/build-with-claude/claude-in-microsoft-foundry) for deployments hosted on Anthropic. There, fast mode has its own model ID: send requests to a `claude-fable-5-2-fast` deployment and leave out `speed`.

   Claude Mythos 5.2 also supports fast mode in Messages API requests. On the Claude API, it costs the same as fast mode for Claude Fable 5.2. [Availability of fast mode](https://platform.claude.com/docs/en/build-with-claude/fast-mode#feature-availability) lists every platform where Claude Mythos 5.2 has fast mode.

   Remove `speed: "fast"` in Claude Managed Agents. Also remove it on any platform or hosting option where [Availability of fast mode](https://platform.claude.com/docs/en/build-with-claude/fast-mode#feature-availability) doesn’t list the model you move to.

7. **Structured outputs in CMEK organizations:** In an organization with [customer-managed encryption keys](https://platform.claude.com/docs/en/manage-claude/cmek), Claude Opus 5.5 supports [structured outputs](https://platform.claude.com/docs/en/build-with-claude/structured-outputs) and Claude Fable 5.2 doesn’t. Remove `strict: true` and `output_config.format` from requests you move, and validate the output in your code.

8. **The default effort is `high`:** Claude Opus 5.5 defaults to `medium`, so a request that omits `effort` runs one level higher on Claude Fable 5.2. The request succeeds, and the change shows up only as different cost, latency, and results. Set `effort` explicitly, then re-run your [effort sweep](https://platform.claude.com/docs/en/build-with-claude/effort#recommended-effort-levels-for-claude-fable-5-2) on your own evals.

9. **A Claude Fable 5.2 executor needs a Claude Fable 5.2 or Claude Mythos 5.2 advisor:** With the [advisor tool](https://platform.claude.com/docs/en/agents-and-tools/tool-use/advisor-tool), which is in beta, a Claude Opus 5.5 executor accepts several advisors, Claude Opus 5.5 and Claude Fable 5.1 among them. A Claude Fable 5.2 executor accepts only Claude Fable 5.2 or Claude Mythos 5.2, and any other advisor returns a 400 error. Set the advisor’s `model` to `claude-fable-5-2` or `claude-mythos-5-2` when you change the executor’s. See [A Claude Fable 5.2 executor needs a Claude Fable 5.2 or Claude Mythos 5.2 advisor](https://platform.claude.com/docs/en/models/fable-5-2/migration-guide#fable-5-2-advisor-pairs).

### Migration checklist

* If your organization has a Legacy ZDR arrangement, enable 30-day retention for the workspace, or confirm eligibility with your Anthropic account team, before anything else.
* Update the model ID from `claude-opus-5-5` to `claude-fable-5-2`.
* Check your [rate limits](https://platform.claude.com/docs/en/api/rate-limits#rate-limits) before you move production traffic. Claude Fable 5.2’s rate limit is separate from Claude Opus 5.5’s, with lower token limits at each tier.
* If your code builds the `messages` array itself, run the test in [Failed prefix checks return a 400 error](https://platform.claude.com/docs/en/models/fable-5-2/migration-guide#fable-5-2-preserved-thinking).
* Handle every `stop_details.category`. If you set an explicit `fallbacks` list, name only Claude Fable 5.2’s permitted targets.
* If a router or fallback moves conversations from Claude Fable 5.2 to Claude Opus 5.5, expect the turns after the switch to run without Claude Fable 5.2’s thinking blocks.
* If you replay stored conversations through a different account, replay each one through the account that produced it, or an account linked to it. The API drops Claude Fable 5.2 thinking blocks that another account produced. See [Accounts and cloud platforms](https://platform.claude.com/docs/en/build-with-claude/preserved-thinking#account-bound-thinking).
* If you use fast mode in Messages API requests, keep `speed: "fast"` only on a platform or hosting option where [Availability of fast mode](https://platform.claude.com/docs/en/build-with-claude/fast-mode#feature-availability) lists the model you move to. On those platforms and hosting options, re-baseline cost against the [fast mode prices](https://platform.claude.com/docs/en/about-claude/pricing#fast-mode-pricing). On every other platform or hosting option, and in Claude Managed Agents, remove `speed: "fast"`. You don’t need the `fast-mode-2026-02-01` beta header. On the Claude API, requests that send it keep working. Claude in Microsoft Foundry is the exception: there, remove `speed: "fast"` and send requests to a `claude-fable-5-2-fast` deployment.
* If you use the advisor tool with Claude Fable 5.2 as the executor, set the advisor’s `model` to `claude-fable-5-2` or `claude-mythos-5-2`.
* In an organization with [customer-managed encryption keys](https://platform.claude.com/docs/en/manage-claude/cmek), remove `strict: true` and `output_config.format`, and validate the output in your code.
* Set `effort` explicitly: Claude Fable 5.2’s default is `high`, where Claude Opus 5.5’s is `medium`, so a request that omits it runs one level higher. Then re-run your [effort sweep](https://platform.claude.com/docs/en/build-with-claude/effort#recommended-effort-levels-for-claude-fable-5-2) on your own evals, and re-baseline cost and latency.
* Check the system prompts, skills, and other instructions you carry over against [Review prompts and harnesses designed for earlier models](https://platform.claude.com/docs/en/build-with-claude/prompt-engineering/prompting-claude-fable-5-2#review-instructions-written-for-earlier-models).

## Migrating to Claude Fable 5.2 from Claude Fable 5

The API surface, context window and output limits, tokenizer, and always-on adaptive thinking all match Claude Fable 5. Claude Fable 5.2 can also return the `"cryptanalysis"` [refusal category](https://platform.claude.com/docs/en/build-with-claude/refusals-and-fallback/reference/categories). Some of the following changes also apply when you move from Claude Mythos 5 to Claude Mythos 5.2. For which ones, see [Migrating to Claude Mythos 5.2 from Claude Mythos 5](https://platform.claude.com/docs/en/models/fable-5-2/migration-guide#migrating-from-claude-mythos-5-to-claude-mythos-5-2).

### Update your model name

```python
model = "claude-fable-5"  # Before
model = "claude-fable-5-2"  # After
```

### Breaking changes

1. **Forced tool choice returns a 400 error:** Claude Fable 5 accepts `tool_choice` `auto`, `none`, `any`, and `tool`. On `claude-fable-5-2`, `{type: "any"}` and `{type: "tool", name: "..."}` return a 400 `invalid_request_error`, and so does the [token counting](https://platform.claude.com/docs/en/build-with-claude/token-counting) endpoint. See [Forced tool use not supported](https://platform.claude.com/docs/en/api/errors#forced-tool-use-not-supported) for the error message.

   To get the tool call without forcing it, leave `tool_choice` at `auto` and name the tool in your instruction. Set `strict: true` on the tool so the call matches your schema. See [Strict tool use](https://platform.claude.com/docs/en/agents-and-tools/tool-use/strict-tool-use). If you forced a tool only to get schema-valid JSON, use [JSON outputs](https://platform.claude.com/docs/en/build-with-claude/structured-outputs#usage) instead. In an organization with [customer-managed encryption keys](https://platform.claude.com/docs/en/manage-claude/cmek), [structured outputs](https://platform.claude.com/docs/en/build-with-claude/structured-outputs) aren’t available for Claude Fable 5.2 or Claude Mythos 5.2. That covers both strict tool use and JSON outputs. There, keep `auto` and the instruction, leave out `strict`, and validate the tool input in your code.

   If your application requires a specific tool call on the current turn, append a [mid-conversation system message](https://platform.claude.com/docs/en/build-with-claude/mid-conversation-system-messages) after the latest `user` turn. Name the tool, say that the call is required for this turn, and tell Claude to open its response with it. Earlier turns stay unchanged, so their prompt cache hits and thinking blocks stay valid. For the platforms where they’re available, see [Mid-conversation system messages and tool changes](https://platform.claude.com/docs/en/build-with-claude/mid-conversation-system-messages). For a turn that must not call tools, `tool_choice: {"type": "none"}` still works. See [Forcing tool use](https://platform.claude.com/docs/en/agents-and-tools/tool-use/define-tools#forcing-tool-use).

2. **Editing earlier turns invalidates thinking blocks:** On Claude Fable 5.2, each `thinking` block is valid only against the `system` prompt, `tools`, and messages that came before it. If any of those changed, a request sending the block back fails the [prefix check](https://platform.claude.com/docs/en/build-with-claude/preserved-thinking/prefix-checks#prefix-check) and gets a 400 error. Retrying the same request body doesn’t clear the error.

   Nothing changes for you if Claude Code, claude.ai, [Claude Managed Agents](https://platform.claude.com/docs/en/managed-agents/overview), or the [Claude Agent SDK](https://code.claude.com/docs/en/agent-sdk/overview) manages your conversation history. If your code builds the `messages` array itself, keep the history append-only. Freeze `system` and `tools` for the session. Make instruction and tool changes with [mid-conversation system messages](https://platform.claude.com/docs/en/build-with-claude/mid-conversation-system-messages), and trim context with server-side [compaction](https://platform.claude.com/docs/en/build-with-claude/compaction) or [context editing](https://platform.claude.com/docs/en/build-with-claude/context-editing). For the platforms where mid-conversation system messages are available, see [Mid-conversation system messages and tool changes](https://platform.claude.com/docs/en/build-with-claude/mid-conversation-system-messages). For what to send instead of each change, see [Change tools or instructions without failing the prefix check](https://platform.claude.com/docs/en/build-with-claude/preserved-thinking/change-tools-or-instructions).

   To find these edits before you switch production traffic, run the test in [Test your code for prefix check failures](https://platform.claude.com/docs/en/build-with-claude/preserved-thinking/fix-bound-to-a-different-conversation#how-to-tell-whether-your-integration-is-impacted) against `claude-fable-5-2`. In production, leave `prefix_mismatch_behavior` at its default, `"error"`, if a mismatch can only mean a bug in your code. To drop the affected blocks and continue without that reasoning while you fix the edit, set it to `"drop_block"` with the `thinking-binding-controls-2026-08-01` beta header. Treat that as a stopgap, not a long-term setting: [dropping blocks can raise output tokens](https://platform.claude.com/docs/en/build-with-claude/preserved-thinking/fix-bound-to-a-different-conversation#drop-block-cost).

3. **Claude Fable 5 can’t read Claude Fable 5.2’s thinking blocks:** Claude Fable 5.2 reads Claude Fable 5’s blocks, so a conversation that moves from `claude-fable-5` onto `claude-fable-5-2` keeps its earlier reasoning.

   If a router switch, a client-side retry, or a [classifier refusal fallback](https://platform.claude.com/docs/en/build-with-claude/refusals-and-fallback) moves a conversation from Claude Fable 5.2 to another model, Claude Fable 5 included, the API drops the blocks that model can’t read. The request succeeds, and you aren’t billed for the dropped input tokens. With the `thinking-binding-controls-2026-08-01` beta header, `input_transformations` lists each dropped block with `reason: "model_binding_mismatch"`. See [Switch models and back](https://platform.claude.com/docs/en/build-with-claude/preserved-thinking#switching-models).

4. **Use the computer use toolset instead of `computer_20251124`:** On Claude Fable 5.2, a `tools` entry of type `computer_20251124` returns a 400 error on every platform except Amazon Bedrock. Claude Fable 5 accepts it with its beta header. Declare the `computer_toolset_20260801` toolset instead (see [Use the computer use toolset instead of `computer_20251124`](https://platform.claude.com/docs/en/models/fable-5-2/migration-guide#fable-5-2-computer-use)).

5. **A Claude Fable 5.2 executor needs a Claude Fable 5.2 or Claude Mythos 5.2 advisor:** With the [advisor tool](https://platform.claude.com/docs/en/agents-and-tools/tool-use/advisor-tool), which is in beta, a Claude Fable 5.2 executor accepts only Claude Fable 5.2 or Claude Mythos 5.2 as its advisor. The other advisors a Claude Fable 5 executor accepts, such as Claude Fable 5 and Claude Opus 5.5, return a 400 error. Set the advisor’s `model` to `claude-fable-5-2` or `claude-mythos-5-2` when you change the executor’s. See [A Claude Fable 5.2 executor needs a Claude Fable 5.2 or Claude Mythos 5.2 advisor](https://platform.claude.com/docs/en/models/fable-5-2/migration-guide#fable-5-2-advisor-pairs).

### Other changes

* **Pricing:** $8 USD per million input tokens and $40 USD per million output tokens, compared with $10 USD and $50 USD on Claude Fable 5. Prompt cache reads are $0.20 USD per million tokens, compared with $1 USD. See [Pricing](https://platform.claude.com/docs/en/about-claude/pricing).
* **Priority Tier:** Claude Fable 5.2 isn’t supported on [Priority Tier](https://platform.claude.com/docs/en/api/service-tiers#supported-models). Claude Fable 5 is. If your organization has a Priority Tier commitment, plan capacity separately.
* **Per-message effort (beta):** To change effort partway through a conversation without losing prompt cache hits, send a [per-message effort](https://platform.claude.com/docs/en/build-with-claude/effort-per-message) `role: "system"` message instead of changing `output_config.effort` between requests. The Per-message effort page lists the platforms where it’s available.

### Migration checklist

* Update the model name from `claude-fable-5` to `claude-fable-5-2`.
* Check your [rate limits](https://platform.claude.com/docs/en/api/rate-limits#rate-limits) before you move production traffic. Claude Fable 5.2 has its own rate limit, separate from the one Claude Fable 5.1 and Claude Fable 5 share.
* Replace forced `tool_choice` (`{type: "any"}` or `{type: "tool", ...}`) with `{type: "auto"}` plus an explicit instruction and `strict: true` tools, or with JSON outputs. Put the instruction in the `user` turn. When your application requires the call, put it in a mid-conversation `role: "system"` message instead, on the platforms that [Mid-conversation system messages](https://platform.claude.com/docs/en/build-with-claude/mid-conversation-system-messages) lists. In an organization with [customer-managed encryption keys](https://platform.claude.com/docs/en/manage-claude/cmek), strict tool use and JSON outputs aren’t available for Claude Fable 5.2. There, keep `{type: "auto"}` and the instruction, and validate the tool input in your code.
* If your code builds the `messages` array itself, run a session against `claude-fable-5-2` with the `thinking-binding-controls-2026-08-01` beta header and `prefix_mismatch_behavior: "drop_block"`, log `input_transformations`, and fix every `prefix_binding_mismatch` entry.
* Keep the history append-only: freeze `system` and `tools` at session start, make mid-session changes with `role: "system"` messages, and trim context on the server. For the platforms where mid-conversation system messages are available, see [Mid-conversation system messages and tool changes](https://platform.claude.com/docs/en/build-with-claude/mid-conversation-system-messages).
* Pick a production `prefix_mismatch_behavior`: `"error"` (the default), or `"drop_block"` as a stopgap while you fix the edits, because [dropping blocks can raise output tokens](https://platform.claude.com/docs/en/build-with-claude/preserved-thinking/fix-bound-to-a-different-conversation#drop-block-cost). Monitor the 400 errors or the `input_transformations` entries.
* Keep passing `thinking` blocks back unchanged on every turn, including empty ones. If a router or fallback can move a conversation from Claude Fable 5.2 to Claude Fable 5, expect Claude Fable 5 to run without Claude Fable 5.2’s blocks.
* If you replay stored conversations through a different account, replay each one through the account that produced it, or an account linked to it. The API drops Claude Fable 5.2 thinking blocks that another account produced. See [Accounts and cloud platforms](https://platform.claude.com/docs/en/build-with-claude/preserved-thinking#account-bound-thinking).
* If you use computer use through `computer_20251124` anywhere except Amazon Bedrock, Claude Fable 5.2 returns a 400 error for that tool. Declare `computer_toolset_20260801` instead and update your agent loop for the toolset.
* If you use the advisor tool with Claude Fable 5.2 as the executor, set the advisor’s `model` to `claude-fable-5-2` or `claude-mythos-5-2`.
* If you change effort between requests, move the change to a per-message effort `role: "system"` message, which is in beta, where your platform supports it.
* If your organization has a Priority Tier commitment, plan capacity separately.
* Handle `stop_reason: "refusal"` and read `stop_details.category`. Consider `fallbacks: "default"`, in beta on the Claude API and Claude Models on Google Cloud (Anthropic managed).
* Re-run your [effort sweep](https://platform.claude.com/docs/en/build-with-claude/effort#recommended-effort-levels-for-claude-fable-5-2) on your own evals, and re-baseline cost and latency.
* Check the system prompts, skills, and other instructions you carry over against [Review prompts and harnesses designed for earlier models](https://platform.claude.com/docs/en/build-with-claude/prompt-engineering/prompting-claude-fable-5-2#review-instructions-written-for-earlier-models).

## Migrating to Claude Mythos 5.2 from Claude Mythos 5

[Claude Mythos 5.2](https://platform.claude.com/docs/en/models/mythos-5-2/overview) is the counterpart to Claude Fable 5.2 for organizations verified through Anthropic’s verification programs, such as the [Cyber Verification Program](https://support.claude.com/en/articles/14604842). Confirm that your organization has access to Claude Mythos 5.2 before you switch model IDs.

Four of the changes in [Migrating to Claude Fable 5.2 from Claude Fable 5](https://platform.claude.com/docs/en/models/fable-5-2/migration-guide#migrating-from-claude-fable-5-to-claude-fable-5-2) apply as written:

* [Forced tool choice returns a 400 error](https://platform.claude.com/docs/en/models/fable-5-2/migration-guide#fable-5-2-forced-tool-choice).
* [Editing earlier turns invalidates thinking blocks](https://platform.claude.com/docs/en/models/fable-5-2/migration-guide#fable-5-2-edited-history).
* [Use the computer use toolset instead of `computer_20251124`](https://platform.claude.com/docs/en/models/fable-5-2/migration-guide#fable-5-2-computer-use).
* A Claude Fable 5.2 or Claude Mythos 5.2 executor [needs one of those two models as its advisor](https://platform.claude.com/docs/en/models/fable-5-2/migration-guide#fable-5-2-advisor-pairs).

Claude Mythos 5.2 reads Claude Mythos 5’s thinking blocks, so a conversation that moves from `claude-mythos-5` onto `claude-mythos-5-2` keeps its earlier reasoning. In the other direction, Claude Mythos 5 can’t read Claude Mythos 5.2’s blocks: the API drops them, and the request succeeds. See [Switch models and back](https://platform.claude.com/docs/en/build-with-claude/preserved-thinking#switching-models).

Claude Mythos 5.2 costs $8 USD per million input tokens and $40 USD per million output tokens, compared with $10 USD and $50 USD on Claude Mythos 5. Prompt cache reads are $0.20 USD per million tokens, compared with $1 USD.

### Update your model name

```python
model = "claude-mythos-5"  # Before
model = "claude-mythos-5-2"  # After
```

### Migration checklist

* Update the model name from `claude-mythos-5` to `claude-mythos-5-2`.
* Replace forced `tool_choice` (`any` or `tool`) with `auto` plus an explicit instruction and `strict: true` tools, or with JSON outputs. In an organization with [customer-managed encryption keys](https://platform.claude.com/docs/en/manage-claude/cmek), strict tool use and JSON outputs aren’t available for Claude Mythos 5.2. There, keep `auto` and the instruction, and validate the tool input in your code.
* If you use computer use through `computer_20251124` anywhere except Amazon Bedrock, Claude Mythos 5.2 returns a 400 error for that tool. Declare `computer_toolset_20260801` instead and update your agent loop for the toolset.
* If you use the advisor tool with Claude Mythos 5.2 as the executor, set the advisor’s `model` to `claude-mythos-5-2` or `claude-fable-5-2`.
* Keep passing `thinking` blocks back unchanged on every turn, including empty ones.
* If you replay stored conversations through a different account, replay each one through the account that produced it, or an account linked to it. The API drops Claude Mythos 5.2 thinking blocks that another account produced. See [Accounts and cloud platforms](https://platform.claude.com/docs/en/build-with-claude/preserved-thinking#account-bound-thinking).
* If your code builds the `messages` array itself, run the test in [Editing earlier turns invalidates thinking blocks](https://platform.claude.com/docs/en/models/fable-5-2/migration-guide#fable-5-2-edited-history) against `claude-mythos-5-2`, fix every `prefix_binding_mismatch` entry, and keep conversation history append-only (see [What counts as a change](https://platform.claude.com/docs/en/build-with-claude/preserved-thinking/prefix-checks#what-counts-as-an-edit)). An append-only history also keeps the prompt cache warm.
* Handle `stop_reason: "refusal"` and read `stop_details.category` before response content. See [Refusals and fallback](https://platform.claude.com/docs/en/build-with-claude/refusals-and-fallback).
* Re-run your effort sweep, and re-baseline cost and latency.
* Check the system prompts, skills, and other instructions you carry over against [Review prompts and harnesses designed for earlier models](https://platform.claude.com/docs/en/build-with-claude/prompt-engineering/prompting-claude-fable-5-2#review-instructions-written-for-earlier-models).

## Migrating to Claude Fable 5.2 from Claude Opus 5

Claude Fable 5.2 uses the same [Messages API](https://platform.claude.com/docs/en/build-with-claude/working-with-messages) and [tool use](https://platform.claude.com/docs/en/agents-and-tools/tool-use/overview) patterns as [Claude Opus 5](https://platform.claude.com/docs/en/models/opus-5/overview). The 1M token context window, 128k max output tokens, the 512-token prompt caching minimum, and [mid-conversation system messages](https://platform.claude.com/docs/en/build-with-claude/mid-conversation-system-messages) carry over. So do the restrictions on prefill and sampling parameters. The following differences apply when you move traffic, or a fallback path, onto Claude Fable 5.2.

### Update your model name

```python
model = "claude-opus-5"  # Before
model = "claude-fable-5-2"  # After
```

### What changes

1. **Thinking can’t be disabled:** Claude Opus 5 accepts `thinking: {type: "disabled"}` at an [effort](https://platform.claude.com/docs/en/build-with-claude/effort) level of `high` or lower. On Claude Fable 5.2, [adaptive thinking](https://platform.claude.com/docs/en/build-with-claude/thinking) is always on, and `thinking: {type: "disabled"}` returns a 400 error at any effort level. Remove the field, and control token spend with lower effort levels. For workloads that ran with thinking disabled, revisit `max_tokens`, which covers thinking plus response text. If that code reads content by position, such as `content[0].text`, select content blocks by `type` instead, because `thinking` blocks come first.

2. **Forced tool choice returns a 400 error:** Claude Opus 5 accepts `tool_choice` `any` and `tool`. Claude Fable 5.2 rejects both. See [Forced tool choice returns a 400 error](https://platform.claude.com/docs/en/models/fable-5-2/migration-guide#fable-5-2-forced-tool-choice) for what to send instead.

3. **Editing earlier turns invalidates thinking blocks:** If your code edits earlier messages, rebuilds `system` or `tools`, or compacts on the client between requests, the thinking blocks after the changed content become invalid. A later request that sends one back to Claude Fable 5.2 gets a 400 error, or, with `prefix_mismatch_behavior` set to `"drop_block"`, the API drops it. See [Editing earlier turns invalidates thinking blocks](https://platform.claude.com/docs/en/models/fable-5-2/migration-guide#fable-5-2-edited-history) for what to change and how to test.

4. **Claude Opus 5 can’t read Claude Fable 5.2’s thinking blocks:** Claude Fable 5.2 reads Claude Opus 5’s blocks, so a conversation that moves from `claude-opus-5` onto `claude-fable-5-2` keeps its earlier reasoning.

   In the other direction, Claude Opus 5 can’t read Claude Fable 5.2’s blocks. A conversation that moves from Claude Fable 5.2 to Claude Opus 5 runs the turns after the switch without Claude Fable 5.2’s reasoning. The API drops those blocks before the model receives them, the request succeeds, and the dropped blocks aren’t billed. See [Switch models and back](https://platform.claude.com/docs/en/build-with-claude/preserved-thinking#switching-models).

5. **Text between tool calls is returned in thinking blocks:** On Claude Opus 5, text the model writes between tool calls comes back as `text` blocks. On Claude Fable 5.2, that narration comes back as progress-update `thinking` blocks, at most one before each tool call. If your interface renders that narration, set `thinking.display` to `"updates"`, which is in beta, to receive the progress updates as text while reasoning stays hidden, or to `"summarized"` to receive both. Then render the non-empty `thinking` blocks between `tool_use` blocks. See [Progress updates](https://platform.claude.com/docs/en/build-with-claude/thinking/progress-updates).

6. **Use the computer use toolset instead of `computer_20251124`:** Claude Opus 5 accepts the earlier `computer_20251124` tool with its beta header. Claude Fable 5.2 returns a 400 error for it on every platform except Amazon Bedrock. See [Use the computer use toolset instead of `computer_20251124`](https://platform.claude.com/docs/en/models/fable-5-2/migration-guide#fable-5-2-computer-use).

7. **Safety classifiers and fallback:** Claude Fable 5.2’s safety classifiers cover a broader set of `stop_details` categories than Claude Opus 5’s classifiers. Expect additional `stop_details.category` values, such as `"bio"`. Handle every category in the [refusal category table](https://platform.claude.com/docs/en/build-with-claude/refusals-and-fallback/reference/categories). To re-run declined requests on another model, set `fallbacks: "default"` or build your own retry. That parameter is in beta on the Claude API and Claude Models on Google Cloud (Anthropic managed), and needs the `server-side-fallback-2026-07-01` beta header. For the permitted fallback targets, see [Permitted fallback models](https://platform.claude.com/docs/en/build-with-claude/refusals-and-fallback/reference/fallback-models#permitted-fallback-models).

8. **Pricing:** Claude Fable 5.2 costs $8 USD per million input tokens and $40 USD per million output tokens, compared with $5 USD and $25 USD for Claude Opus 5. Prompt cache reads are $0.20 USD per million tokens, compared with $0.50 USD. See [Pricing](https://platform.claude.com/docs/en/about-claude/pricing).

9. **Data retention is required:** Claude Fable 5.2 requires 30-day data retention and isn’t available under a legacy zero data retention (Legacy ZDR) arrangement unless expressly authorized by Anthropic. Claude Opus 5 is available under Legacy ZDR. On the Claude API, a request from an organization or workspace without 30-day retention returns a 400 `invalid_request_error`. See [Model-specific data retention requirements](https://platform.claude.com/docs/en/manage-claude/api-and-data-retention#model-specific-data-retention-requirements).

10. **Fast mode:** Claude Opus 5 supports [fast mode](https://platform.claude.com/docs/en/build-with-claude/fast-mode) (`speed: "fast"`) in research preview, with the `fast-mode-2026-02-01` beta header. Claude Fable 5.2 supports it in Messages API requests on the Claude API without the header. Requests that send the header keep working. Fast mode for Claude Fable 5.2 costs $16 USD per million input tokens and $80 USD per million output tokens, compared with $10 USD and $50 USD for Claude Opus 5 in fast mode. See [Fast mode pricing](https://platform.claude.com/docs/en/about-claude/pricing#fast-mode-pricing).

    Claude Fable 5.2 also supports fast mode on [Claude Models on Google Cloud (Anthropic managed)](https://platform.claude.com/docs/en/build-with-claude/claude-models-on-google-cloud/anthropic-managed), with the same `speed: "fast"` setting.

    Claude Fable 5.2 also supports fast mode on [Claude Models on Google Cloud (Google managed)](https://platform.claude.com/docs/en/build-with-claude/claude-models-on-google-cloud/google-managed), with the same `speed: "fast"` setting. Google Cloud sets its prices there. See [Cloud platform pricing](https://platform.claude.com/docs/en/about-claude/pricing#cloud-platform-pricing).

    Claude Fable 5.2 also supports fast mode on [Claude in Microsoft Foundry](https://platform.claude.com/docs/en/build-with-claude/claude-in-microsoft-foundry) for deployments hosted on Anthropic. There, fast mode has its own model ID: send requests to a `claude-fable-5-2-fast` deployment and leave out `speed`.

    Claude Mythos 5.2 also supports fast mode in Messages API requests without the header. On the Claude API, it costs the same as fast mode for Claude Fable 5.2. [Availability of fast mode](https://platform.claude.com/docs/en/build-with-claude/fast-mode#feature-availability) lists every platform where Claude Mythos 5.2 has fast mode.

    Remove `speed: "fast"` in Claude Managed Agents. Also remove it if [Availability of fast mode](https://platform.claude.com/docs/en/build-with-claude/fast-mode#feature-availability) doesn’t list the model you move to.

11. **Structured outputs in CMEK organizations:** In an organization with [customer-managed encryption keys](https://platform.claude.com/docs/en/manage-claude/cmek), Claude Opus 5 supports [structured outputs](https://platform.claude.com/docs/en/build-with-claude/structured-outputs) and Claude Fable 5.2 doesn’t. Remove `strict: true` and `output_config.format` from requests you move, and validate the output in your code.

12. **A Claude Fable 5.2 executor needs a Claude Fable 5.2 or Claude Mythos 5.2 advisor:** With the [advisor tool](https://platform.claude.com/docs/en/agents-and-tools/tool-use/advisor-tool), which is in beta, a Claude Opus 5 executor accepts several advisors, Claude Opus 5 and Claude Fable 5.1 among them. A Claude Fable 5.2 executor accepts only Claude Fable 5.2 or Claude Mythos 5.2, and any other advisor returns a 400 error. Set the advisor’s `model` to `claude-fable-5-2` or `claude-mythos-5-2` when you change the executor’s. See [A Claude Fable 5.2 executor needs a Claude Fable 5.2 or Claude Mythos 5.2 advisor](https://platform.claude.com/docs/en/models/fable-5-2/migration-guide#fable-5-2-advisor-pairs).

### Migration checklist

* If your organization has a Legacy ZDR arrangement, enable 30-day retention for the workspace, or confirm eligibility with your Anthropic account team, before anything else.
* Update the model ID from `claude-opus-5` to `claude-fable-5-2`.
* Check your [rate limits](https://platform.claude.com/docs/en/api/rate-limits#rate-limits) before you move production traffic. Claude Fable 5.2’s rate limit is separate from Claude Opus 5’s, with lower token limits at each tier.
* Remove any `thinking: {type: "disabled"}` configuration. Control token spend with lower effort levels, revisit `max_tokens`, and select content blocks by `type`.
* Pass `thinking` blocks back unchanged on every turn, including empty ones. In a tool-use loop, send them back with the tool results. See [Send thinking blocks back](https://platform.claude.com/docs/en/build-with-claude/thinking/reference/blocks#send-thinking-blocks-back).
* Replace forced `tool_choice` (`any` or `tool`) with `auto` plus an explicit instruction and `strict: true` tools, or with JSON outputs. In an organization with [customer-managed encryption keys](https://platform.claude.com/docs/en/manage-claude/cmek), strict tool use and JSON outputs aren’t available for Claude Fable 5.2. There, keep `auto` and the instruction, and validate the tool input in your code.
* If your code builds the `messages` array itself, run the test in [Editing earlier turns invalidates thinking blocks](https://platform.claude.com/docs/en/models/fable-5-2/migration-guide#fable-5-2-edited-history) against `claude-fable-5-2`, fix every `prefix_binding_mismatch` entry, and keep the history append-only.
* If you use computer use through `computer_20251124` anywhere except Amazon Bedrock, Claude Fable 5.2 returns a 400 error for that tool. Declare `computer_toolset_20260801` instead and update your agent loop for the toolset.
* If you use the advisor tool with Claude Fable 5.2 as the executor, set the advisor’s `model` to `claude-fable-5-2` or `claude-mythos-5-2`.
* If a router or fallback moves conversations from Claude Fable 5.2 to Claude Opus 5, expect the turns after the switch to run without Claude Fable 5.2’s thinking blocks.
* If you replay stored conversations through a different account, replay each one through the account that produced it, or an account linked to it. The API drops Claude Fable 5.2 thinking blocks that another account produced. See [Accounts and cloud platforms](https://platform.claude.com/docs/en/build-with-claude/preserved-thinking#account-bound-thinking).
* If your interface renders text between tool calls, set `thinking.display` to `"updates"`, which is in beta, or to `"summarized"`, and render the non-empty `thinking` blocks.
* Handle every `stop_details.category`. If you set an explicit `fallbacks` list, name only Claude Fable 5.2’s permitted targets.
* If you use fast mode in Messages API requests on the Claude API, keep `speed: "fast"` only if [Availability of fast mode](https://platform.claude.com/docs/en/build-with-claude/fast-mode#feature-availability) lists the model you move to. If you keep it, re-baseline cost against the [fast mode prices](https://platform.claude.com/docs/en/about-claude/pricing#fast-mode-pricing). Remove `speed: "fast"` in Claude Managed Agents. You don’t need the `fast-mode-2026-02-01` beta header, and requests that send it keep working.
* In an organization with [customer-managed encryption keys](https://platform.claude.com/docs/en/manage-claude/cmek), remove `strict: true` and `output_config.format`, and validate the output in your code.
* Re-run your [effort sweep](https://platform.claude.com/docs/en/build-with-claude/effort#recommended-effort-levels-for-claude-fable-5-2) on your own evals, and re-baseline cost and latency.
* Check the system prompts, skills, and other instructions you carry over against [Review prompts and harnesses designed for earlier models](https://platform.claude.com/docs/en/build-with-claude/prompt-engineering/prompting-claude-fable-5-2#review-instructions-written-for-earlier-models).

## Migrating to Claude Fable 5.2 from Claude Opus 4.8 or earlier

Read this section to the end. Then, work through [Migrating to Claude Fable 5.2 from Claude Opus 5](https://platform.claude.com/docs/en/models/fable-5-2/migration-guide#migrating-from-claude-opus-5-to-claude-fable-5-2) with `claude-opus-4-8` as the model ID you replace. Where the two sections differ, follow this one.

The Claude Opus 5 section applies to code on Claude Opus 4.8 because the two models share these traits:

* **Request parameters:** Both accept `thinking: {type: "disabled"}`, forced tool choice, and the `computer_20251124` tool.
* **Text between tool calls:** Both return the text between tool calls as `text` blocks.
* **Data retention:** Both are available under legacy zero data retention (Legacy ZDR) arrangements.
* **Pricing:** Both cost $5 USD per million input tokens and $25 USD per million output tokens. Prompt cache reads cost $0.50 USD per million tokens.

The rest of this section covers what else changes when you move from Claude Opus 4.8. It also gives the extra steps for earlier models.

### What changes

1. **Thinking runs on requests that omit it:** On Claude Opus 4.8, thinking is off unless you ask for it. On Claude Fable 5.2, a request with no `thinking` field runs with adaptive thinking. Responses can carry `thinking` blocks before `text` blocks, so select content blocks by `type` instead of reading `content[0].text`. In a tool-use loop, send the `thinking` blocks back unchanged with the tool results, including empty ones. Thinking tokens are billed as output tokens, and `max_tokens` covers thinking plus response text. Revisit `max_tokens`, and lower `effort` where you want less thinking. Claude Fable 5.2 reads the thinking blocks from earlier Claude Opus 4.8 turns, so a conversation that moves onto `claude-fable-5-2` keeps that reasoning.

2. **Lower prompt caching minimum:** The minimum cacheable prompt length on Claude Fable 5.2 is 512 tokens, down from 1,024 tokens on Claude Opus 4.8. Prompts that were too short to cache can create cache entries, with no code changes required. See [Prompt caching](https://platform.claude.com/docs/en/build-with-claude/prompt-caching#cache-limitations).

3. **Priority Tier isn’t supported:** Claude Opus 4.8 supports [Priority Tier](https://platform.claude.com/docs/en/api/service-tiers#supported-models). Claude Fable 5.2 doesn’t. If your organization has a Priority Tier commitment, plan capacity separately.

4. **Advice from the advisor tool comes back encrypted:** With the [advisor tool](https://platform.claude.com/docs/en/agents-and-tools/tool-use/advisor-tool), which is in beta, a Claude Opus 4.8 executor can pair with an advisor that returns its advice as plaintext, such as Claude Opus 4.8. The only advisors a Claude Fable 5.2 executor accepts, Claude Fable 5.2 and Claude Mythos 5.2, return the advice encrypted, as an `advisor_redacted_result` block, so your client can’t read its text. If your code reads the advice text, remove that dependency. See [Result variants](https://platform.claude.com/docs/en/agents-and-tools/tool-use/advisor-tool#result-variants).

5. **Fast mode is available:** Claude Fable 5.2 supports [fast mode](https://platform.claude.com/docs/en/build-with-claude/fast-mode) in Messages API requests. Fast mode is not available on Claude Opus 4.8, where requests with `speed: "fast"` return an error. What you do depends on whether your requests set `speed: "fast"`:

   * **Without `speed: "fast"`:** Change nothing. Fast mode is opt-in.
   * **With `speed: "fast"`:** On Claude Fable 5.2, these requests can run in fast mode at [fast mode prices](https://platform.claude.com/docs/en/about-claude/pricing#fast-mode-pricing). If you don’t want fast mode, remove `speed`. If you do, follow the fast mode item under [What changes from Claude Opus 5](https://platform.claude.com/docs/en/models/fable-5-2/migration-guide#what-changes-from-claude-opus-5), which says what to send on each platform.

   Leave `speed` out of any request that you still send to Claude Opus 4.8, such as a retry.

### Extra steps for Claude Opus 4.7 or earlier

To prepare your code for Claude Fable 5.2, apply every group that includes your current model:

* **Claude Opus 4.7 or earlier:**

  * Remove any context-window beta header.
  * If your code rebuilds the history to update instructions, send a [mid-conversation system message](https://platform.claude.com/docs/en/build-with-claude/mid-conversation-system-messages) instead.

* **Claude Opus 4.6 or earlier:**

  * Remove `temperature`, `top_p`, and `top_k`.
  * Remove `thinking: {type: "enabled", budget_tokens: N}`, and [choose an effort level](https://platform.claude.com/docs/en/build-with-claude/effort#recommended-effort-levels-for-claude-fable-5-2) instead.
  * [Recount your prompts](https://platform.claude.com/docs/en/build-with-claude/token-counting), because the same text can take more tokens. Then, revisit `max_tokens` (java, php: `maxTokens`; csharp, go: `MaxTokens`) and any compaction triggers.
  * If you send images, budget for their [higher resolution and token cost](https://platform.claude.com/docs/en/build-with-claude/vision#evaluate-image-size). Update any code that [rescales coordinates](https://platform.claude.com/docs/en/build-with-claude/vision-coordinates#rescale-coordinates-when-you-cannot-pre-resize).

* **Claude Opus 4.5 or earlier:**

  * Replace assistant prefills with system prompt instructions.
  * Parse tool input with a standard JSON parser.
  * Replace `output_format` with `output_config.format` (ruby: `output_config.format_`; java, php: `outputConfig.format`; csharp, go: `OutputConfig.Format`). If your organization uses [customer-managed encryption keys](https://platform.claude.com/docs/en/manage-claude/cmek), send neither, and validate the JSON in your code.
  * Remove the `effort-2025-11-24` and `interleaved-thinking-2025-05-14` beta headers.
  * Remove the `fine-grained-tool-streaming-2025-05-14` beta header, and [turn on fine-grained streaming](https://platform.claude.com/docs/en/agents-and-tools/tool-use/fine-grained-tool-streaming#how-to-use-fine-grained-tool-streaming) for each user-defined tool that needs it.

* **Claude Opus 4.1 or earlier:**

  * Move to the latest versions of the [text editor](https://platform.claude.com/docs/en/agents-and-tools/tool-use/text-editor-tool), [code execution](https://platform.claude.com/docs/en/agents-and-tools/tool-use/code-execution-tool#upgrade-to-latest-tool-version), and [computer use](https://platform.claude.com/docs/en/agents-and-tools/tool-use/computer-use-tool) tools. Name the text editor `str_replace_based_edit_tool`, and remove any code that uses its `undo_edit` command.
  * Handle the `refusal` and `model_context_window_exceeded` [stop reasons](https://platform.claude.com/docs/en/build-with-claude/handling-stop-reasons).
  * If your code matches a tool call’s string parameters exactly, allow for trailing newlines.
  * Remove the `token-efficient-tools-2025-02-19` and `output-128k-2025-02-19` beta headers.
  * Review your prompts against [Prompting best practices](https://platform.claude.com/docs/en/build-with-claude/prompt-engineering/claude-prompting-best-practices).

### Migration checklist

* Work through the [Claude Opus 5 checklist](https://platform.claude.com/docs/en/models/fable-5-2/migration-guide#migration-checklist-fable-5-2-from-opus-5) with `claude-opus-4-8` as the model ID you replace.
* Review workloads that ran without a `thinking` field. On Claude Fable 5.2 they run with thinking, so revisit `max_tokens`, lower `effort` where you want less thinking, and select content blocks by `type`.
* Check that any code that parses the `thinking` field treats it as display text only. Set `thinking.display` to `"summarized"` to receive readable summaries.
* Review prompts near the caching minimum: prompts of 512 tokens or more can create cache entries.
* If your organization has a Priority Tier commitment, plan capacity separately.
* If you use the advisor tool and your code reads the advice text, remove that dependency: the advice arrives as an encrypted `advisor_redacted_result` block.
* If your requests set `speed: "fast"`, remove `speed`. To use fast mode on Claude Fable 5.2 instead, follow the fast mode item under [What changes from Claude Opus 5](https://platform.claude.com/docs/en/models/fable-5-2/migration-guide#what-changes-from-claude-opus-5).
* Run a fresh effort sweep on your own evals rather than carrying over a setting tuned for Claude Opus 4.8.
* On Claude Opus 4.7 or earlier, also follow the [extra steps for those models](https://platform.claude.com/docs/en/models/fable-5-2/migration-guide#extra-steps-from-claude-opus-4-7).