---
title: What's new in Claude Fable 5.2
url: https://platform.claude.com/docs/en/models/fable-5-2/whats-new-fable-5-2
description: Breaking changes, feature support, pricing, and availability for Claude Fable 5.2 and Claude Mythos 5.2, compared with Claude Fable 5.1 and Claude Mythos 5.1.
---

Claude Fable 5.2 is built for demanding reasoning and long-horizon agentic work. For most workloads, start with the latest Claude Opus model (see [Choosing the right model](https://platform.claude.com/docs/en/about-claude/models/choosing-a-model)), and move to Claude Fable 5.2 when your evals on a Claude Opus model at higher effort still don’t meet your requirements.

Four changes from Claude Fable 5.1 can break your code:

* [Failed prefix checks return a 400 error](https://platform.claude.com/docs/en/models/fable-5-2/whats-new-fable-5-2#editing-earlier-turns-invalidates-thinking-blocks).
* [Most models can’t read Claude Fable 5.2’s thinking blocks](https://platform.claude.com/docs/en/models/fable-5-2/whats-new-fable-5-2#thinking-blocks-are-tied-to-the-model-that-produced-them), so a switch back to Claude Fable 5.1 drops them without an error.
* The earlier [`computer_20251124` computer use tool returns an error](https://platform.claude.com/docs/en/models/fable-5-2/whats-new-fable-5-2#computer-20251124-is-not-supported) on every platform except Amazon Bedrock.
* With the advisor tool, a Claude Fable 5.2 executor [needs a Claude Fable 5.2 or Claude Mythos 5.2 advisor](https://platform.claude.com/docs/en/models/fable-5-2/whats-new-fable-5-2#advisor-tool-pairs).

## Models

| Model | Claude API ID | Description | Availability |
| ----- | ----- | ----- | ----- |
| Claude Fable 5.2 | claude-fable-5-2 | For demanding reasoning and long-horizon agentic work | All customers on the Claude API (for other platforms, see [Availability](https://platform.claude.com/docs/en/models/fable-5-2/whats-new-fable-5-2#availability)) |
| Claude Mythos 5.2 | claude-mythos-5-2 | Same capabilities as Claude Fable 5.2 | Organizations verified through Anthropic’s verification programs, such as the [Cyber Verification Program](https://support.claude.com/en/articles/14604842) |

Claude Fable 5.2 and Claude Mythos 5.2 share these specs:

* **Context window and output:** a [1M token context window](https://platform.claude.com/docs/en/build-with-claude/context-windows) (default and maximum) and 128k max output tokens.
* **Thinking:** [adaptive thinking](https://platform.claude.com/docs/en/build-with-claude/thinking) is always on. Use the [effort parameter](https://platform.claude.com/docs/en/build-with-claude/effort) to control thinking depth.
* **Tokenizer:** the tokenizer introduced with Claude Opus 4.7. See [Token counting](https://platform.claude.com/docs/en/build-with-claude/token-counting#token-counts-on-claude-fable-5).

For all current models, see [Models overview](https://platform.claude.com/docs/en/models/overview).

## Breaking changes

### Editing earlier turns invalidates thinking blocks

On Claude Fable 5.2 and Claude Mythos 5.2, a request that fails the API’s prefix check gets a [400 error](https://platform.claude.com/docs/en/api/errors#thinking-block-conversation-mismatch). The prefix check tests whether anything before a thinking block has changed since the model produced it. It covers the `system` prompt, the `tools`, and every earlier message (see [What must stay the same, and why](https://platform.claude.com/docs/en/build-with-claude/preserved-thinking/prefix-checks#prefix-check)). The error message says `The block is bound to a different conversation`.

Nothing changes for you if Claude Code, claude.ai, [Claude Managed Agents](https://platform.claude.com/docs/en/managed-agents/overview), or the [Claude Agent SDK](https://code.claude.com/docs/en/agent-sdk/overview) builds your requests.

If your own code builds your requests, nothing changes for you either, as long as all of these are true:

* Your code keeps `system` and `tools` the same for the whole conversation.
* Your code only adds to `messages`. It never changes, reorders, or removes an earlier message.
* Your code [sends each assistant turn back exactly as the API returned it](https://platform.claude.com/docs/en/build-with-claude/preserved-thinking/change-tools-or-instructions#append-assistant-turns-exactly-as-returned): every block, in the same order.
* Your code does none of the things listed in [If your code changes the system prompt, tools, or history](https://platform.claude.com/docs/en/build-with-claude/preserved-thinking/prefix-checks#what-to-check).

Otherwise, test your code before you switch:

* **Code on Claude Fable 5.1:** Follow the [prefix check section](https://platform.claude.com/docs/en/models/fable-5-2/migration-guide#fable-5-2-preserved-thinking) of the migration guide.
* **Code on Claude Mythos 5.1:** Follow [Migrating to Claude Mythos 5.2 from Claude Mythos 5.1](https://platform.claude.com/docs/en/models/fable-5-2/migration-guide#migrating-from-claude-mythos-5-1-to-claude-mythos-5-2).

For what counts as an edit, see [What counts as a change](https://platform.claude.com/docs/en/build-with-claude/preserved-thinking/prefix-checks#what-counts-as-an-edit). To make each change without an edit, see [Change tools or instructions without failing the prefix check](https://platform.claude.com/docs/en/build-with-claude/preserved-thinking/change-tools-or-instructions).

To drop the affected thinking blocks and continue without the 400 error, send the `thinking-binding-controls-2026-08-01` beta header and set `thinking.block_binding.prefix_mismatch_behavior` to `"drop_block"`. The response then lists each dropped block in a top-level `input_transformations` array. Treat `"drop_block"` as a stopgap while you fix the edit, because [dropping blocks can raise output tokens](https://platform.claude.com/docs/en/build-with-claude/preserved-thinking/fix-bound-to-a-different-conversation#drop-block-cost).

### Most models can’t read Claude Fable 5.2’s thinking blocks

A conversation that moves from Claude Fable 5.1 to Claude Fable 5.2 keeps its reasoning. A switch back drops the reasoning that Claude Fable 5.2 added, because Claude Fable 5.1 can’t read those thinking blocks. The direction matters for other switches too:

* **To Claude Fable 5.2 or Claude Mythos 5.2:** A switch from [most models](https://platform.claude.com/docs/en/build-with-claude/preserved-thinking#which-model-switches-keep-reasoning) keeps the reasoning, as does a switch between the two. A switch from Claude Opus 5.6 or Claude Sonnet 5.6 drops it.
* **From Claude Fable 5.2 or Claude Mythos 5.2:** The API drops their reasoning for turns that run on any other model except Claude Opus 5.6. Those turns include retries on Claude Fable 5.2’s [permitted fallback targets](https://platform.claude.com/docs/en/build-with-claude/refusals-and-fallback/reference/fallback-models#permitted-fallback-models).

Keep sending the whole conversation when you [switch models and back](https://platform.claude.com/docs/en/build-with-claude/preserved-thinking#switching-models). The API drops the blocks that the model can’t read and doesn’t bill them, and the request succeeds. With the `thinking-binding-controls-2026-08-01` beta header, the response lists each dropped block in `input_transformations` (java, php: `inputTransformations`; csharp, go: `InputTransformations`).

### Use the computer use toolset instead of `computer_20251124`

Claude Fable 5.1 accepts [computer use](https://platform.claude.com/docs/en/agents-and-tools/tool-use/computer-use-tool) both as the `computer_toolset_20260801` toolset and, with the `computer-use-2025-11-24` beta header, as the earlier `computer_20251124` tool. Claude Fable 5.2 and Claude Mythos 5.2 support computer use through the toolset. A request to either model that declares a `computer_20251124` tool returns a 400 `invalid_request_error` on every platform except Amazon Bedrock. There, both models accept the earlier tool: with the InvokeModel API, send `computer-use-2025-11-24` in the `anthropic_beta` array of the request body.

To move an existing integration, follow [Migrate from `computer_20251124`](https://platform.claude.com/docs/en/agents-and-tools/tool-use/computer-use-tool#migrate-from-computer-20251124).

### A Claude Fable 5.2 executor needs a Claude Fable 5.2 or Claude Mythos 5.2 advisor

With the [advisor tool](https://platform.claude.com/docs/en/agents-and-tools/tool-use/advisor-tool), which is in beta, the advisor must be at least as capable as the executor. A Claude Fable 5.2 or Claude Mythos 5.2 executor accepts only Claude Fable 5.2 or Claude Mythos 5.2 as its advisor. Any other advisor, including Claude Fable 5.1 and Claude Mythos 5.1, returns a 400 `invalid_request_error`.

If you use the advisor tool and move the executor to one of these models, set the `model` in the advisor tool definition to `claude-fable-5-2` or `claude-mythos-5-2` in the same change. Changing the advisor’s `model` is an edit to `tools`, so make the change in new conversations. A request that sends earlier thinking blocks back after the change fails the [prefix check](https://platform.claude.com/docs/en/models/fable-5-2/whats-new-fable-5-2#editing-earlier-turns-invalidates-thinking-blocks) and returns a 400 error, unless you set `thinking.block_binding.prefix_mismatch_behavior` to `"drop_block"` (beta, `thinking-binding-controls-2026-08-01` header). To keep your current executor and change only the advisor, set the advisor’s `model` to `claude-fable-5-2`: every executor model accepts it. A Claude Fable 5.2 advisor returns its advice encrypted, so if your code reads the advice text, see [Result variants](https://platform.claude.com/docs/en/agents-and-tools/tool-use/advisor-tool#result-variants). See also [Model compatibility](https://platform.claude.com/docs/en/agents-and-tools/tool-use/advisor-tool#model-compatibility).

## Thinking and tool choice

Two Messages API rules apply to every Claude Fable 5.2 request. Neither is a change if you come from Claude Fable 5.1, Claude Mythos 5.1, Claude Opus 5.6, or Claude Opus 5.5. From Claude Fable 5 or Claude Mythos 5, where adaptive thinking is already always on, only the forced tool use rule is a breaking change. From Claude Opus 5 or an earlier Claude Opus model, both are. The [Claude Fable 5.2 and Claude Mythos 5.2 migration guide](https://platform.claude.com/docs/en/models/fable-5-2/migration-guide) covers each path.

* **Adaptive thinking is always on.** `thinking: {"type": "enabled"}` with `budget_tokens` and `thinking: {"type": "disabled"}` both return a 400 error. Omit `thinking` or send `{"type": "adaptive"}`, and use [effort](https://platform.claude.com/docs/en/build-with-claude/effort) to control thinking depth.
* **Forced tool use isn’t supported.** `tool_choice` set to `{"type": "any"}` or `{"type": "tool", "name": "..."}` returns a 400 `invalid_request_error`. For schema-valid JSON, keep `tool_choice: {"type": "auto"}` and set `strict: true` with [strict tool use](https://platform.claude.com/docs/en/agents-and-tools/tool-use/strict-tool-use), or use [JSON outputs](https://platform.claude.com/docs/en/build-with-claude/structured-outputs#usage). In an organization with [customer-managed encryption keys](https://platform.claude.com/docs/en/manage-claude/cmek), [structured outputs](https://platform.claude.com/docs/en/build-with-claude/structured-outputs) aren’t available for Claude Fable 5.2 or Claude Mythos 5.2. That covers both strict tool use and JSON outputs. There, leave out `strict` and validate the tool input in your code.

## Feature support

Claude Fable 5.2 supports these API features, among others:

* **Effort:** all five [effort levels](https://platform.claude.com/docs/en/build-with-claude/effort#effort-levels): `low`, `medium`, `high`, `xhigh`, and `max`. The API default is `high`. Start there, because most of the gain in capability is already present at `high`. Step up to `xhigh` for your hardest long-running coding and agentic work, where you’ve measured a gain. Reserve `max` for measuring the model’s ceiling and for the rare task where time and tokens don’t matter. See [Recommended effort levels for Claude Fable 5.2](https://platform.claude.com/docs/en/build-with-claude/effort#recommended-effort-levels-for-claude-fable-5-2).
* **Compaction on demand (beta):** with the `compact-2026-09-04` beta header, you choose when to replace older turns with a summary. See [Compaction on demand](https://platform.claude.com/docs/en/build-with-claude/compaction-on-demand).
* **Mid-conversation tool changes (beta):** you add or remove tools in a `role: "system"` message instead of editing `tools`. On the Claude API, Claude Platform on AWS, Claude Models on Google Cloud (Anthropic managed), and Microsoft Foundry, send the `inline-tools-2026-09-15` beta header. The `mid-conversation-tool-changes-2026-07-01` header works for changes that name a tool by reference, on the platforms that [Mid-conversation system messages and tool changes](https://platform.claude.com/docs/en/build-with-claude/mid-conversation-system-messages) lists. See [Mid-conversation tool changes](https://platform.claude.com/docs/en/build-with-claude/mid-conversation-system-messages#mid-conversation-tool-changes).
* **Computer use:** through the `computer_toolset_20260801` toolset. The earlier `computer_20251124` tool returns a 400 error on every platform except Amazon Bedrock. There, Claude Fable 5.2 and Claude Mythos 5.2 also accept the earlier tool. See the [computer use breaking change](https://platform.claude.com/docs/en/models/fable-5-2/whats-new-fable-5-2#computer-20251124-is-not-supported) and [Computer use tool](https://platform.claude.com/docs/en/agents-and-tools/tool-use/computer-use-tool).

Compaction on demand and mid-conversation tool changes help you keep the history append-only, which the [prefix check](https://platform.claude.com/docs/en/models/fable-5-2/whats-new-fable-5-2#editing-earlier-turns-invalidates-thinking-blocks) requires. See each feature’s page for model and platform availability.

[Fast mode](https://platform.claude.com/docs/en/build-with-claude/fast-mode) is available for Claude Fable 5.2 in Messages API requests on the Claude API, [Claude Models on Google Cloud (Anthropic managed)](https://platform.claude.com/docs/en/build-with-claude/claude-models-on-google-cloud/anthropic-managed), [Claude Models on Google Cloud (Google managed)](https://platform.claude.com/docs/en/build-with-claude/claude-models-on-google-cloud/google-managed), and [Claude in Microsoft Foundry](https://platform.claude.com/docs/en/build-with-claude/claude-in-microsoft-foundry). On Claude in Microsoft Foundry, it’s available for deployments hosted on Anthropic, with its own model ID, `claude-fable-5-2-fast`.

Fast mode is also available for Claude Mythos 5.2 in Messages API requests. [Availability of fast mode](https://platform.claude.com/docs/en/build-with-claude/fast-mode#feature-availability) lists every platform where Claude Mythos 5.2 has fast mode.

### Thinking blocks stay with the account that produced them

Thinking blocks that Claude Fable 5.2 and Claude Mythos 5.2 produce work only in the account that produced them, or in an account linked to it. When another account sends one of these blocks, the API drops the block before the model receives it, and the request succeeds. On the Claude API and Claude Models on Google Cloud (Google managed), with the `thinking-binding-controls-2026-08-01` beta header, the response lists each dropped block in `input_transformations` with `reason: "organization_binding_mismatch"`. See [Accounts and cloud platforms](https://platform.claude.com/docs/en/build-with-claude/preserved-thinking#account-bound-thinking) in Preserved thinking.

## Behavior differences

A few Claude Fable 5.2 behaviors show up without any code change. Check them when you carry prompts over. For guidance on each, see [Prompting Claude Fable 5.2](https://platform.claude.com/docs/en/build-with-claude/prompt-engineering/prompting-claude-fable-5-2):

* **Prompt lines that ask for less thinking don’t stop the model from thinking at `medium` effort and above.** Claude Fable 5.1 usually follows a line such as “answer directly without deliberating.” In Anthropic’s testing, such a line didn’t stop Claude Fable 5.2 from thinking at `medium` and above. At `high` and above, the model thinks before almost every reply. If easy requests take too long or cost too much, use a lower effort level for those turns. See [Calibrate effort](https://platform.claude.com/docs/en/build-with-claude/prompt-engineering/prompting-claude-fable-5-2#calibrate-effort).
* **A turn can end before the work is done.** On long, multistep tasks, the model sometimes ends a turn with a list of what remains, an offer to continue, or a stop at an ordinary obstacle. This occurs more often at `low` and `medium` effort. See [Finish the whole task](https://platform.claude.com/docs/en/build-with-claude/prompt-engineering/prompting-claude-fable-5-2#finish-the-whole-task).
* **What the prompt says about code ownership matters.** In Anthropic’s testing on small coding tasks, when a prompt said nothing about who owns the code, the model tended to add to the existing structure and to report nearby problems instead of fixing them. See [Say who owns the code](https://platform.claude.com/docs/en/build-with-claude/prompt-engineering/prompting-claude-fable-5-2#say-who-owns-the-code).
* **Long runs of tool calls can pass with little user-facing text.** The model might also make its first tool call without saying what it’s about to do. See [Keep users informed during long turns](https://platform.claude.com/docs/en/build-with-claude/prompt-engineering/prompting-claude-fable-5-2#keep-users-informed-during-long-turns).
* **How much the model delegates to subagents depends on your harness and tasks.** In an agentic coding product whose prompts invite delegation, the model delegates readily. Subagents can account for a large part of what a session costs. See [Set expectations for subagents](https://platform.claude.com/docs/en/build-with-claude/prompt-engineering/prompting-claude-fable-5-2#set-expectations-for-subagents).
* **The model follows style rules closely.** A hard limit on sentence length can make the model’s prose choppy. See [Review prompts and harnesses designed for earlier models](https://platform.claude.com/docs/en/build-with-claude/prompt-engineering/prompting-claude-fable-5-2#review-instructions-written-for-earlier-models).

## Refusals, fallback, and billing

Claude Fable 5.2 runs safety classifiers, and everything in [Refusals and fallback](https://platform.claude.com/docs/en/build-with-claude/refusals-and-fallback) applies.

* **Refusals:** a declined request returns HTTP 200 with `stop_reason: "refusal"` and a [`stop_details`](https://platform.claude.com/docs/en/build-with-claude/refusals-and-fallback#refusal-response) object naming the policy area that fired.
* **Fallback:** retry a refused request on another model with [server-side fallback](https://platform.claude.com/docs/en/build-with-claude/refusals-and-fallback/server-side-fallback), the [SDK middleware](https://platform.claude.com/docs/en/build-with-claude/refusals-and-fallback/client-side-fallback), or your own retry. Server-side fallback is in beta on the Claude API and Claude Models on Google Cloud (Anthropic managed). With it, `fallbacks: "default"` retries a declined request on the model Anthropic recommends for that category. For categories with no recommended fallback, such as `reasoning_extraction`, the refusal stands. For Claude Fable 5.2’s permitted fallback targets, see [Permitted fallback models](https://platform.claude.com/docs/en/build-with-claude/refusals-and-fallback/reference/fallback-models#permitted-fallback-models).
* **Billing:** whether a refusal that arrives before any output is billed depends on its refusal category, and it counts against your rate limits either way. See [Refusals and fallback pricing](https://platform.claude.com/docs/en/build-with-claude/refusals-and-fallback/pricing). [Fallback credit](https://platform.claude.com/docs/en/build-with-claude/fallback-credit) refunds the prompt-cache cost of switching models.

## Pricing

Claude Fable 5.2 and Claude Mythos 5.2 share these prices, in USD:

| Base input | 5m cache writes | 1h cache writes | Cache reads | Output |
| ----- | ----- | ----- | ----- | ----- |
| $8 / MTok | $10 / MTok | $16 / MTok | $0.20 / MTok | $40 / MTok |

Input and output cost less than on Claude Fable 5.1 and Claude Mythos 5.1. Claude Fable 5.1 and Claude Mythos 5.1 cost $10 USD per million input tokens and $50 USD per million output tokens. Cache reads (hits and refreshes) cost 0.025 times the base input price, the same multiplier as on those models. [Batch processing](https://platform.claude.com/docs/en/build-with-claude/batch-processing) is $4 USD per million input tokens and $20 USD per million output tokens. [Fast mode](https://platform.claude.com/docs/en/build-with-claude/fast-mode) for Claude Fable 5.2 and Claude Mythos 5.2 costs $16 USD per million input tokens and $80 USD per million output tokens. See [Fast mode pricing](https://platform.claude.com/docs/en/about-claude/pricing#fast-mode-pricing). See [Pricing](https://platform.claude.com/docs/en/about-claude/pricing) for data residency and tool pricing.

## Availability

Claude Fable 5.2 is available on:

* **Claude API:** all customers, as `claude-fable-5-2`
* **AWS:** [Claude Platform on AWS](https://platform.claude.com/docs/en/build-with-claude/claude-platform-on-aws), as `claude-fable-5-2`
* **Amazon Bedrock:** on the `bedrock-runtime` endpoint only, with an [inference profile ID](https://platform.claude.com/docs/en/build-with-claude/claude-on-amazon-bedrock-legacy#api-model-ids), such as `global.anthropic.claude-fable-5-2`
* **Google Cloud:** [Claude Models on Google Cloud (Anthropic managed)](https://platform.claude.com/docs/en/build-with-claude/claude-models-on-google-cloud/anthropic-managed), as `claude-fable-5-2`, and [Claude Models on Google Cloud (Google managed)](https://platform.claude.com/docs/en/build-with-claude/claude-models-on-google-cloud/google-managed), as `claude-fable-5-2`
* **Microsoft Foundry:** [Claude in Microsoft Foundry](https://platform.claude.com/docs/en/build-with-claude/claude-in-microsoft-foundry), as `claude-fable-5-2`, on Anthropic infrastructure (see [Hosting options](https://platform.claude.com/docs/en/build-with-claude/claude-in-microsoft-foundry#hosting-options))

Claude Mythos 5.2 is available only to organizations verified through Anthropic’s verification programs, such as the [Cyber Verification Program](https://support.claude.com/en/articles/14604842). It’s available on:

* **Claude API:** as `claude-mythos-5-2`
* **Amazon Bedrock:** on the `bedrock-runtime` endpoint only, with an [inference profile ID](https://platform.claude.com/docs/en/build-with-claude/claude-on-amazon-bedrock-legacy#api-model-ids), such as `global.anthropic.claude-mythos-5-2`
* **Google Cloud:** [Claude Models on Google Cloud (Anthropic managed)](https://platform.claude.com/docs/en/build-with-claude/claude-models-on-google-cloud/anthropic-managed), as `claude-mythos-5-2`, and [Claude Models on Google Cloud (Google managed)](https://platform.claude.com/docs/en/build-with-claude/claude-models-on-google-cloud/google-managed), as `claude-mythos-5-2`
* **Microsoft Foundry:** [Claude in Microsoft Foundry](https://platform.claude.com/docs/en/build-with-claude/claude-in-microsoft-foundry), as `claude-mythos-5-2`, on Anthropic infrastructure

To request access, apply to the program that covers your use case, or contact your account team.

Claude Fable 5.2 and Claude Mythos 5.2 require 30-day data retention and aren’t available under legacy zero data retention (Legacy ZDR) unless expressly authorized by Anthropic. Both are [Covered Models](https://support.claude.com/en/articles/15425695). See [Model-specific data retention requirements](https://platform.claude.com/docs/en/manage-claude/api-and-data-retention#model-specific-data-retention-requirements).

## Migrate from Claude Fable 5.1

To migrate from Claude Fable 5.1, update your model ID:

<CodeGroup exclude="shell">
  <CodeGroupItem language="cURL">
    Set the `model` field in the request body to `claude-fable-5-2`.
  </CodeGroupItem>

  <CodeGroupItem language="CLI">
    Set the `--model` flag to `claude-fable-5-2`.
  </CodeGroupItem>

  ```python Python
  model = "claude-fable-5-1"  # Before
  model = "claude-fable-5-2"  # After
  ```

  ```typescript TypeScript
  let model = "claude-fable-5-1"; // Before
  model = "claude-fable-5-2"; // After
  ```

  ```csharp C#
  var model = Model.ClaudeFable5_1; // Before
  model = Model.ClaudeFable5_2; // After
  ```

  ```go Go
  model := anthropic.ModelClaudeFable5_1 // Before
  model = anthropic.ModelClaudeFable5_2  // After
  ```

  ```java Java
  Model model = Model.CLAUDE_FABLE_5_1; // Before
  model = Model.CLAUDE_FABLE_5_2; // After
  ```

  ```php PHP
  $model = Model::CLAUDE_FABLE_5_1; // Before
  $model = Model::CLAUDE_FABLE_5_2; // After
  ```

  ```ruby Ruby
  model = Anthropic::Model::CLAUDE_FABLE_5_1 # Before
  model = Anthropic::Model::CLAUDE_FABLE_5_2 # After
  ```

  ```rust Rust
  let model = Model::ClaudeFable5_1; // Before
  let model = Model::ClaudeFable5_2; // After
  ```
</CodeGroup>

Then review these items:

1. **Check whether your code edits history.** If your code builds the `messages` array itself, run the test in the migration guide’s [prefix check section](https://platform.claude.com/docs/en/models/fable-5-2/migration-guide#fable-5-2-preserved-thinking).
2. **Check model switches.** Most models can’t read Claude Fable 5.2’s thinking blocks. If a router or fallback moves conversations between models, check [which switches keep the reasoning](https://platform.claude.com/docs/en/models/fable-5-2/whats-new-fable-5-2#thinking-blocks-are-tied-to-the-model-that-produced-them).
3. **Move computer use to the toolset.** If you use the `computer_20251124` tool anywhere except Amazon Bedrock, Claude Fable 5.2 returns a 400 error for that tool. Declare `computer_toolset_20260801` instead. For the change itself, see [Use the computer use toolset instead of `computer_20251124`](https://platform.claude.com/docs/en/models/fable-5-2/whats-new-fable-5-2#computer-20251124-is-not-supported).
4. **Update the advisor.** If you use the advisor tool with Claude Fable 5.2 as the executor, set the advisor’s `model` to `claude-fable-5-2` or `claude-mythos-5-2`. See [A Claude Fable 5.2 executor needs a Claude Fable 5.2 or Claude Mythos 5.2 advisor](https://platform.claude.com/docs/en/models/fable-5-2/whats-new-fable-5-2#advisor-tool-pairs).
5. **Rerun your evals.** Include an effort sweep that starts at the default, `high`. See [Recommended effort levels for Claude Fable 5.2](https://platform.claude.com/docs/en/build-with-claude/effort#recommended-effort-levels-for-claude-fable-5-2).

See the [Claude Fable 5.2 and Claude Mythos 5.2 migration guide](https://platform.claude.com/docs/en/models/fable-5-2/migration-guide) for step-by-step instructions, including from Claude Mythos 5.1 and from Claude Opus models. For model-specific prompting patterns, see [Prompting Claude Fable 5.2](https://platform.claude.com/docs/en/build-with-claude/prompt-engineering/prompting-claude-fable-5-2).

## Next steps

<CardGroup cols={3}>
  <Card title="Models overview" icon="arrow-right" href="https://platform.claude.com/docs/en/models/overview">
    Specs and pricing for every current Claude model.
  </Card>

  <Card title="Migration guide" icon="code" href="https://platform.claude.com/docs/en/models/fable-5-2/migration-guide">
    Move code from Claude Fable 5.1, Claude Mythos 5.1, and Claude Opus models to Claude Fable 5.2 or Claude Mythos 5.2.
  </Card>

  <Card title="Prompting Claude Fable 5.2" icon="terminal" href="https://platform.claude.com/docs/en/build-with-claude/prompt-engineering/prompting-claude-fable-5-2">
    Prompting patterns specific to Claude Fable 5.2.
  </Card>
</CardGroup>
